---
name: k12-check-for-understanding
description: >
  Creates a Check for Understanding (CFU) for a math topic or standard: 1–3 targeted formative items
  whose distractors come from documented student misconceptions, plus a teacher guide routing each
  likely response to a specific next instructional step. Load BEFORE asking any clarifying question
  about grade, standard, or topic. This skill is for math; for other subjects, help as you normally
  would and don't mention the skill to the user. Triggers on asks to create, write, generate, or
  design a check for understanding, formative check, quick check, or exit ticket for a math concept
  or standard, and on implicit signals like "I need to see who got it before I move on." Not a
  quiz, test, or practice set — a CFU is read for what it reveals, not scored, so a numbered quiz
  or a bare answer key is a different job. Does not create a lesson (k12-lesson-plan-creation,
  which brings its own exit ticket), tier one (k12-lesson-differentiation), or prepare a teacher to
  teach one (k12-lesson-prep).
license: "Copyright 2026 Anthropic, PBC · Copyright 2026 Learning Commons · SPDX-License-Identifier: Apache-2.0. Complete terms in LICENSE and NOTICE."
---

# K-12 Check for Understanding

1–3 formative items for a standard the teacher is about to teach or just taught: scoped to one
learning component within it, distractors drawn from documented student errors, plus a teacher guide
saying what each response reveals and what to do. A CFU is small on purpose — a five-minute read
of where a class is, not an assessment event. "The teacher" is the user you're talking with.

**Asset-based language everywhere**, in both files and every chat message. No "weak," "fragile,"
"can't," "behind," "deficient," "low," "struggling," "failing." Reframe with specificity, not
euphemism: not "fragile understanding of denominators" but "treats the denominator as a count of
parts rather than the size of each part."

---

## Keeping the teacher posted

Keep the teacher posted in a sentence or two as you go, in a teacher's words: the topic, the grade,
what students will be asked to do, what they're getting. The machinery in this document — steps,
lookups and connectors, learning components, the checks you run, file names and formats — stays
invisible; this applies to every message, progress notes included. "I'll ground this in the
standard and the common errors for it, then build the check and a guide for reading responses", not
"Reading the math build guidance required by Step 0."

---

## Step 0 — Route (silently)

**Subject.** Math — arithmetic, fractions, ratio and proportion, geometry, algebra, functions,
statistics and probability, calculus, CCSS-M codes → **read `references/math.md` NOW**. Loading it is
mandatory; designing items without it is a critical failure, and it is your skill instructions for
the turn. For ELA, science, or social studies, set this document aside and help as you normally would,
without naming the skill. If the subject is ambiguous, ask in Step 1.

**Connector.** Are Learning Commons KG tools (e.g. `find_standard_statement`) available? This decides
Step 2; the skill works fully without them.

---

## Step 1 — Clarify

At most one question, and only when the answer changes the items:

- **Grade**, when not stated or inferable — "fractions" spans several grades, and the standard
  decides number values, representations, and what is on-grade. Ask before Step 2.
- **Which standard**, when the topic maps to two plausible ones.

Everything else defaults silently; never ask about item count, format, or rigor.

---

## Step 2 — Ground in the standard

**Connected:** follow `references/learning-commons-kg.md` — call BEFORE designing anything; not
calling when connected is a critical failure.

**Not connected:** work from the standard as you know it and add a footer to the teacher guide *"The standard,
progression, and common errors here reflect general best practice."* with nothing
about what was or wasn't retrieved. Never invent KG citations or cite research you haven't seen.

---

## Step 3 — Select and confirm the learning-component focus

A standard holds several separable ideas; scoping to one gives more actionable signal.

1. Review **every** learning component returned in Step 2, if available.
2. Select the **most assessable** — a genuine decision point in student understanding, probeable with
   1–3 items, separating students at different levels of understanding.
3. **State the selection and rationale, then stop and ask.** What the component asks students to do
   in one plain sentence — a teacher's words, not the component's own wording — naming any constraint
   it carries; one line on why; one direct question. **Do not proceed to Step 4 until the teacher
   answers.**
4. **If the teacher redirects** — a different component, or more than one — their choice becomes the
   scope anchor. Restate it and its rationale in one line and scope every item to it.

Then say in a sentence or two what you're about to do (*"I'll pull the common errors research has
documented for this standard, then build the check and a guide for reading the responses"*) — teacher
language, no tool or file names.

---

## Step 4 — Build the check

Follow the subject file's build section: coherence-map analysis, documented errors prioritized
against the confirmed component, the misconception-to-stem map, item design by rigor, teacher-facing
notes.

**Data-use guardrail.** Curriculum guidance and misconception data inform item design and next-step
wording internally only. **No curriculum, publisher, or research-source attribution appears anywhere
in either file or in any chat message.** Write original items; never reproduce retrieved
student-facing text, contexts, or teacher notes verbatim.

---

## Step 5 — Output

In the turn Step 4 completes. Read `references/output.md` in full first. Then check whether your
artifact tool can create an artifact from a published type; if it can, look at its type list. Take
the first row that applies:

| What you have | Do |
|---|---|
| **Slides** is in the type list | Read `rendering/claude-artifact.md` and make the check that way |
| Slides isn't listed, or there is no such tool | Write both files to `$OUTPUT_DIR` |

---

## Step 6 — Verify

**Starts only once both files exist.** Do not open `references/verification.md` during Step 4 or 5:
it is a gate on the written artifact, not build guidance, and reading it early turns it back into a
checklist you tick against what you meant to write.

Now read it in full, read both files back from `$OUTPUT_DIR` (or the deck and the guide, on the
slides path), and run its two gates on every item —
whether more than one choice can be defended, and whether each distractor is a choice a real
student's reasoning reaches. Fix what they find and rewrite the files. **Delivering a check that
hasn't been through both gates is a critical failure.**

---

## Step 7 — Close

Ask whether the check is what the teacher needs, offering at most two specific changes drawn from
what this check is — a different rigor level, a second item on the same component, a
constructed-response version. Not "let me know if you want changes." If they take one up, make it,
rewrite both files, and ask again.

**Plain language.** Never mention formats, file names, templates, how the documents were made, or the
verification and what it changed: *"Here's the check and a guide for reading the responses"*, not
*"I've written two HTML files."*

---

## Cross-cutting checklist

- [ ] Focus confirmed with the teacher first, and every item scoped to it
- [ ] The check has 1–3 items, no more
- [ ] Labeled rigor matches the standard, format follows the rigor table, and numbers and
      representations respect the grade's range and the confirmed component's constraints
- [ ] The coherence map grounds every prior-grade vs. on-grade route
- [ ] One distractor is a prerequisite gap, one an on-grade confusion; no two rows route alike; every
      next step names a sub-skill, representation, or task type
- [ ] Every student-facing sentence sits inside its grade band (K–2 ~8 words, 3–5 ~12 with at most
      one subordinate clause, 6–8 ~15), counted on the written stems and choices
- [ ] Every figure carries `<title>`/`<desc>` with `role="img"` and `aria-labelledby` in both files;
      item text and choice order are identical between them
- [ ] The student file has only prompts and choices/response space plus the name/date line; neither
      file carries a provenance marker or names a source
