# ELA — differentiation pedagogy

Loaded by `k12-lesson-differentiation` when the subject is **ela**.

## Identify the source lesson and curriculum

Detect which scenario applies:

**Scenario A — Source lesson exists in the prior conversation**
If a lesson was produced or discussed earlier in this conversation, use it directly. Do NOT re-ask the teacher to share it.

**Scenario B — Teacher uploads a source lesson**
Read the file first. Confirm: grade level, ELA strand (reading, writing, or combined), standard, learning objective, and lesson structure. Also identify the text(s) used if present. If the file is unreadable on first attempt, surface the error clearly and ask the teacher to re-share. Do NOT silently fabricate a lesson.

**Scenario B2 — Teacher links a source lesson by URL**
Fetch the URL and read its content first. Then confirm grade level, ELA strand, standard, learning objective, lesson structure, and text(s) used exactly as in Scenario B. If the fetch fails or returns unusable content, surface the error clearly and ask the teacher to paste the lesson text or upload the file. Do NOT silently fabricate a lesson.

**Fetching the lesson completes Step 1 only — it does NOT replace standards grounding.** Continue to Step 2 — Ground in standards. Skipping Step 2 after a URL fetch is the same critical failure as skipping it for an uploaded lesson.

**Scenario C — No source lesson present**
Ask before proceeding:
> "Happy to differentiate. Do you have a specific lesson in mind? You can paste it, share a file, or tell me the grade + strand (reading, writing, or both) + standard and I'll work from that."

---

## Standards grounding

Follow **Step 2 — Ground in standards** in SKILL.md: if the Learning Commons Knowledge Graph
is connected, use the ELA section of `references/learning-commons-kg.md`; if not,
proceed from best knowledge and add the disclaimer footer to the teacher plan.

**State-aware standard resolution:** When state is known from Step 0, use state ELA framework
codes in all output. Pass jurisdiction in the KG call per learning-commons-kg.md.


## The differentiation rules

Apply all eight rules to every differentiated lesson.

### R1 — Output structure

**1 cohesive teacher-facing differentiation plan + 3 pure student-ready materials. NEVER 3 hybrid per-level lesson plans.**

The hybrid pattern — 3 per-level documents each mixing teacher notes and student tasks — is a specific failure mode. The teacher plan covers all levels in one document; the student materials are student-only, with no teacher notes, look-fors, or rationale.

### R2 — Standard and strand scope preservation

**Every tier addresses the original standard. Every learning component stays in play across all tiers.**

ELA lessons commonly interweave multiple literacy strands — reading comprehension, vocabulary, and writing — within a single lesson. Differentiation must address each strand present. Do not drop a strand for below-level students; scaffold it instead.

The standard's most demanding element (e.g., identifying an author's argument, writing a claim with evidence) is exactly what below-level students most need to encounter with supports — not the element to remove.

**Engagement must be preserved at the Below tier.** Do not assign richer texts or prompts to At/Above and drill-like work to Below. All tiers work with the same text and same essential question — with different supports, not different tasks.

### R3 — Text access: same text, different scaffolds

**All three tiers work with the same grade-level text. Text complexity is not adjusted — access to the text is.**

This is the foundational ELA differentiation principle. Handing below-level students an easier text closes off grade-level engagement rather than building toward it. Instead, scaffold how students access the grade-level text.

The tiers map to a progression from supported access to independent analysis:

| Tier | Cognitive entry point |
|---|---|
| Below | Supported access → scaffolded production. Student works with the grade-level text using chunked reading, pre-taught vocabulary, annotation guides, and sentence supports to reach the task. |
| At | Standard engagement. Student reads the grade-level text and completes the task as designed. |
| Above | Independent analysis / synthesis. Student reads the grade-level text and moves beyond retrieval to author's craft, evaluation, cross-text connection, or generative production. |

When the KG names a prerequisite standard, identify what reading or writing skill students already have from that standard — and build the below-level scaffold to bridge from that prior skill to the grade-level task.

**For writing lessons:** keep the same prompt and writing purpose across tiers. What varies is structural support (frames, organizers, models). Do not reduce the writing purpose (e.g., do not convert an argument to a summary for below-level students).

### R3.5 — Foundational literacy prerequisite check (K–5 only)

**For lessons in grades K–5, determine whether the below-level student's likely barrier is a decoding/fluency gap or a comprehension/vocabulary gap before selecting scaffolds. These require different responses.**

Decoding and reading fluency are hard prerequisites for comprehension work — not gaps that comprehension scaffolds can compensate for. A student who cannot decode the text fluently cannot be scaffolded into comprehension of it. This is the most common failure mode in K–5 below-level differentiation: applying comprehension scaffolds to a student whose root problem is foundational.

**By grade band:**

- **K–2:** Phonics or decoding gaps are possible, especially if the student is receiving Tier 2 support. Comprehension scaffolds are appropriate as concurrent supports but treat them as such — not as root-cause interventions.
- **3–5:** Default below-level profile is a fluency ceiling — adequate decoding accuracy, low automaticity, which taxes working memory and degrades comprehension. Prioritize fluency-supporting structures (read-aloud permission, partner reading, echo reading) alongside comprehension scaffolds. This is the highest-risk grade band for misidentification: a student who appears to have a comprehension problem may actually have a fluency gap.

**If the primary barrier appears to be decoding or fluency, add a flag to the teacher plan under BELOW TIER. For example:**

> *"⚠ Foundational literacy note: If students cannot read this text aloud fluently, comprehension scaffolds will not close the gap — the prerequisite need is decoding/fluency intervention delivered separately. Read-aloud is an appropriate access bridge while that support is in place, not a substitute for it."*

Do not include this flag for grades 6–12 unless there is a specific signal of a late-identified reading disability. At those grades, below-level comprehension difficulty is more likely caused by vocabulary gaps, thin background knowledge, or weak inference skills.

### R4 — Below-level scaffolds

**Scaffolds support thinking without revealing answers. Use sentence supports, graphic organizers, annotation cues, and vocabulary supports. NEVER answer-revealing hints. NEVER simplified content substitutes.**

Failure modes to avoid:

- ❌ Substituting an easier text, passage, or writing prompt for below-level students. This removes grade-level engagement, not a scaffold.
- ❌ Reducing writing purpose (e.g., changing argument to summary, or multi-paragraph to single sentence) when the standard requires the original form.
- ❌ Pre-filled graphic organizers that leave only a blank for the final answer.
- ❌ Telling students what the text is about before they read (comprehension-revealing prereading).
- ❌ Sentence starters that answer the task ("The author argues that slavery was wrong because…") rather than structuring the student's own thinking ("The author argues that ______ because ______").

Acceptable scaffolds:

- ✓ Chunked reading with guided annotation cues: "As you read this paragraph, mark: the main idea (circle), one piece of evidence (underline), one word you don't know (?)"
- ✓ Vocabulary support: 3–5 pre-taught key terms, defined in student-friendly language, available during reading and writing.
- ✓ Sentence supports that structure thinking without completing it: "The author uses ______ to show ______." / "My claim is ______. One reason is ______."
- ✓ Graphic organizers matched to the literacy task (see table below).
- ✓ Read-aloud or partner reading permission (teacher-side, not embedded in worksheet) — appropriate as an access bridge for students with decoding gaps who are receiving phonics intervention separately. Not a substitute for that intervention. See R3.5.
- ✓ Reduced number of text evidence examples required — while preserving the task type (e.g., find 1 example instead of 3, not switch to a different task type).

#### Literacy task → primary scaffold

Select the primary scaffold based on the literacy task, not the grade level:

| Literacy task | Primary scaffold |
|---|---|
| Reading comprehension (narrative) | Story map: character / problem / event sequence / resolution |
| Reading comprehension (informational) | Main idea + evidence organizer |
| Argumentative / opinion writing | Claim–reason–evidence frame |
| Narrative writing | Story spine or structured story map |
| Informational / explanatory writing | Web organizer → paragraph frame |
| Text analysis (author's craft, structure) | Annotation guide + "The author does ______ to ______" frame |
| Compare/contrast (texts or characters) | T-chart or Venn with labeled categories |
| Vocabulary in context | Word map: definition / example / non-example / sentence |

Use this table to pick the **primary scaffold** before applying the density cap. If the lesson spans multiple task types, pick the scaffold for the task where below-level students most need support.

The test: does the scaffold leave the intellectual work to the student, or does it perform the work for the student? If the latter, it is not a scaffold.

#### Scaffold density cap

**Cap embedded scaffolds at 1–2 per task.** Over-scaffolding shifts cognitive load to navigating supports rather than engaging with text or writing — equally harmful as under-scaffolding.

| Type | Counts toward cap? |
|---|:-:|
| Embedded — printed on every task (organizer, sentence support, annotation cue) | YES |
| Header-level features — vocabulary box, sentence supports at top of page | NO |
| Teacher-side supports — read-aloud permission, conferring prompts, manipulatives | NO |

**Pick a primary scaffold first.** Only add a second if it contributes a genuinely different mode (e.g., visual organizer + linguistic frame). If the second scaffold asks the student to do the same mental work as the primary, drop it.

### R5 — Required pedagogical infrastructure

**Every differentiated lesson must include all four:**

| Section | What it is | Where |
|---|---|---|
| **Formative check** | Concrete mid-lesson or end-of-lesson prompt to gauge readiness — a tiered exit ticket counts. Not "monitor students." | Teacher plan + per-level student materials |
| **Anchor activity** | Standard-aligned task for early finishers. Not busywork. Should connect to the ELA strand of the lesson (e.g., independent reading, writer's notebook extension). Written student-facing in `shared.anchor_activity` and printed on every student material — an anchor activity that exists only as a plan description is a failure. | Teacher plan + all three student materials |
| **Flexible-grouping language** | Tier assignments tied to THIS lesson's evidence, explicitly revisable based on formative check results. Not static reading-level tracks. | Teacher plan |
| **Per-level misconception / common error notes** | Common errors specific to each tier + teacher prompt + signal for pulling a small group. For reading: comprehension errors; for writing: craft or structure errors. | Teacher plan |

In addition: **each student material ends with one open-ended or reflective prompt, present on all three tiers** — e.g., "What do you think the author's main purpose was? Use evidence from the text." / "What was the hardest part of your writing? What would you change?" This is not optional for any tier. Store it as `shared.reflect_prompt` and name it in each tier's **Worksheet tasks** line in the teacher plan — a printed task the plan never mentions is a failure.

### R6 — Invisible modifications

**Same text / same prompt / same core task across tiers where pedagogically possible. Only the supports differ.**

What can differ: scaffolds embedded in the student materials; optional teacher-provided supports during conferring; the extension or reflection prompt depth.

What should NOT differ: the text students read; the writing purpose or prompt; the structural challenge the standard targets; the topic or context.

**Do not announce scaffold removals to students.** If a scaffold appears in Task 1 but not Task 3, its absence is silent — no label, aside, or comment (e.g., no "(No organizer this time)" or "Try it without the frame"). The scaffold simply does not appear; students encounter the task on its own terms.

For writing: use the same prompt across all tiers by default. The number of required examples or the structural support may vary, but the task must not.

For reading: do not create a "below-level version" of the text by simplifying sentences or reducing length. If the text is truly inaccessible (e.g., due to student language status), flag this in the teacher plan as a separate ELD consideration — not a standard differentiation tier.

### R7 — Within-level progressive scaffolding

**Each tier's student materials sequence tasks with progressive cognitive demand. Not uniform difficulty.**

#### Below-level fade pattern

| Task | Embedded scaffolds | Pattern |
|---|:-:|---|
| Task 1 | Up to 2 | Scaffolded |
| Task 2 | Up to 1 | Guided |
| Task 3+ | 0 embedded | Independent |
| Exit ticket | 0–1 | Mastery check |

The goal is a true fade (2 → 1 → 0), not uniform scaffold density across all tasks.

#### Above-level extension quality test

Every above-level extension must answer: **what new thinking does this require that the at-level student isn't already doing?** If you cannot name new thinking, the extension is cosmetic and should not ship.

A real ELA extension requires at least one of:

| Type | What it requires |
|---|---|
| Author's craft analysis | Move from "what does the text say" to "why did the author make this choice and what effect does it create." |
| Perspective shift | Retell from another character's/narrator's point of view; argue the opposing claim; rewrite from a different rhetorical purpose. |
| Cross-text synthesis | Connect to a second text, comparing argument, structure, author perspective, or theme. |
| Structural insight | Generalization about genre, structure, or author strategy the at-level task treats as a single instance. |
| Open generative task | Student produces something new: original piece in the author's style, counterargument, question for class discussion. |
| Forward-standard preview | A real conceptual element from a higher-grade ELA standard — not just its vocabulary. |

Reject if: more of the same, notation/vocabulary swap only, or restatement.

If only one meaningful extension fits, include only that one.

### R8 — Scope and defaults

**If tier scope is not specified, ask ONE combined question before generating:**

> "I'll differentiate this into below / at / above grade-level tiers — are those the right three? And any specific learner needs I should know about (ELL levels, IEP goals)? If not, I'll apply UDL defaults (sentence supports and vocabulary support across all tiers)."

If scope is already specified, apply defaults silently and proceed.

**Defaults applied silently when not specified:**
- Tiers: below / at / above
- UDL features: sentence supports and vocabulary glossary in **all three** student materials (not Below only — rubric O5)
- Scope: full lesson (all phases + exit ticket)
- Text: same grade-level text across all tiers (never substituted)

**Default below-level profile absent formative data:**

When no diagnostic data is available (no ORF scores, running records, phonics screener results, or exit ticket data), design for the most likely profile by grade band:

- **K–2:** Phonics or decoding gaps are possible. Apply comprehension scaffolds as concurrent supports; include read-aloud permission as a teacher-side option; check whether a foundational literacy flag (R3.5) is warranted.
- **3–5:** Default profile is a fluency ceiling — adequate decoding accuracy, low automaticity. Prioritize fluency-supporting structures (read-aloud permission, partner/echo reading) alongside comprehension scaffolds. Vocabulary pre-teaching is the second lever.
- **6–8 and 9–12:** Default profile is vocabulary and background knowledge gaps. Academic Tier 2 and Tier 3 vocabulary is the most common bottleneck. Scaffold semantics and syntax first; decoding is likely sufficient for word recognition.

Without formative data, assume the below-level student has gaps in the most proximal prerequisite for the lesson's primary literacy skill: for comprehension-focused lessons, vocabulary and fluency; for writing-focused lessons, organizational and sentence-level structure.

**After generating the tiered plan, prompt the teacher for formative data:**

> *"Do you have any reading data — ORF scores, running records, a phonics screener, or writing samples — that could help me target the right scaffolds? Even informal notes on where students got stuck would help."*

Adjust the prompt by grade band:
- **K–5:** Ask specifically for ORF scores, running records, or phonics screener results. This is the highest-stakes FA follow-up in ELA — whether the below-level student has a decoding gap vs. a comprehension gap changes the entire scaffold approach. Comprehension scaffolds built for a decoding-gap student waste instructional time.
- **6–12:** Ask for exit ticket results or writing samples showing where inference or argument structure breaks down. FA data here usually confirms the default assumption (vocabulary/background knowledge) rather than inverting it.

Do not treat the FA follow-up as optional for K–5. The default tiered plan is a best-guess; the gap between a decoding student and a comprehension student is too consequential to leave unconfirmed when data may be available.

---

### Document content — teacher plan (`id: teacher_plan`) — max 3 pages

**Length budget: ~1,200 words rendered (the 3-page cap in practice).** Tighten the tier
sections and overview before touching the closers (Flexible Grouping, Why this works, Next
Steps) — the most common overrun is a Worksheet tasks line that restates student-material
content instead of naming it.

The outline below defines the content and order of the teacher plan document's `sections`:
each `##` heading becomes one section, its body becomes that section's blocks (use
`from_shared` blocks for the standard, misconceptions, and exit ticket; `labeled` blocks for
the bold fields).

```markdown
# Differentiation Plan: [Lesson Title]

**Standard:** [verbatim]  **Grade:** [X]  **Strand:** [RL/RI/W/SL/L]  **Duration:** [X min]  **Curriculum:** [name if confirmed / General]
*Learner needs: [If no specific needs were provided: "UDL defaults applied — sentence supports and vocabulary support across all tiers." If learner needs were specified, describe them here instead.]*

## Learning Objective
[Same objective across all tiers — preserved from source lesson]

## Differentiation Overview
[1 short paragraph, ≤3 sentences: approach, text confirmed as shared across all tiers,
prerequisite named by code + short gist (for K–5, note if the foundational literacy flag
applies per R3.5), forward standard named by code + gist. Never paste full standard text
here — the target standard is already verbatim in the header. Use CCSS if state uses
CCSS/CCSS-aligned. Source from state vertical alignment when state is known; footnote CCSS code
when using as proxy for a non-CCSS state.]

## Tier Design
[ONE `table` block — never three labeled paragraph stacks. Columns: Below (Group A) / At (Group B) / Above (Group C).
Rows (a cell may be "—" where a field doesn't apply to that tier):
- **Grounded in** — Below: concept-level prerequisite by code + gist from CCSS vertical
  alignment. Above: forward standard by code + gist. At: "—".
- **Scaffolds / extension** — fragments, ≤25 words per cell: Below scaffolds in play; At
  supports; Above extension + which R7 quality type it meets.
- **Conferring move** — one specific prompt per tier.
- **Worksheet tasks** — ≤40 words per cell, written LAST: read that tier's FINAL student
  material's blocks top-to-bottom and name every printed task in order — tasks by name with
  their printed scaffolds (e.g. "First read (annotation guide), Central-idea organizer,
  Summary"), every tier-only add-on or extension sub-part by its printed heading, exit
  ticket, "If you finish early" anchor task, Reflect prompt. List items; don't restate their
  text. Name nothing unprinted — no "on request" supports, no planned organizer the material
  dropped. Never copy another tier's cell.]


[Then ONE `callout` (note style): misconception / common error watch — pattern + teacher
prompt, ≤2 sentences per tier that needs one.]

[K–5 only, if applicable — a SECOND `callout` (note style), the foundational literacy flag:
⚠ If students cannot read this text aloud fluently, comprehension scaffolds will not close
the gap — the prerequisite need is decoding/fluency intervention delivered separately.
Read-aloud is an appropriate access bridge while that support is in place, not a substitute
for it.]

## Formative Check
[Two required elements:
1. **Mid-lesson checkpoint:** A specific check during reading or writing work time — name the trigger or artifact (e.g., "After the annotation task, collect two student samples: if neither can identify the central idea, pause and re-model the annotation move before moving to the writing task"). 'Circulate and observe' does not pass.
2. **Exit ticket with explicit sort criteria:** State what a student must produce or demonstrate to land in each bucket for THIS lesson, e.g.: "Got it — [e.g., names the central idea and cites two pieces of text evidence] / Almost there — [e.g., names the central idea but cites only one piece of evidence or misidentifies a supporting detail] / Needs re-teaching — [e.g., cannot name the central idea independently]." Generic bucket labels without lesson-specific criteria do not pass.]

## Anchor Activity
[`from_shared: anchor_activity` — the same student-facing task printed on every student material — plus one teacher-only line: when to deploy it and why it requires genuine ELA thinking]

## Flexible Grouping
[Current tier assignments, the evidence or basis for placement (e.g., "Placed based on prior writing sample / ORF score / exit ticket on [standard]" or "Default profile applied — no diagnostic data available"), and an explicit statement that groups are revisable after the formative check]

## Why this works (1)
[One specific tier design choice + reasoning]

## Why this works (2)
[A second specific tier design choice + reasoning]

## Next Steps
**Got it (exit ticket passes):** [connect to forward standard or upcoming lesson]
**Almost there:** [targeted small-group or conferring move — specific gap to address]
**Needs re-teaching:** [specific reteach strategy or Tier 2/3 flag if gap is persistent]

```

### Document content — student materials (`id: worksheet_group_a` / `worksheet_group_b` / `worksheet_group_c`)

No teacher notes, look-fors, or rationale. All three include: vocabulary glossary + sentence
frames + the "If you finish early" anchor task + open-ended reflective prompt (rubric O5 —
UDL across all tiers) — all pulled from `shared` so they are identical across tiers by
construction.

Format by strand:

| Lesson strand | Student material format |
|---|---|
| Reading | Reading guide: text excerpt(s) if needed, annotation prompts, comprehension tasks, response prompt |
| Writing | Writing frame: mentor text excerpt (if in lesson), planning organizer, drafting space with scaffolds |
| Combined | Reading tasks followed by writing tasks, scaffolds at the appropriate fade per R7 |

```markdown
# [Group A / Group B / Group C] — [Lesson Title]

**Name:** _________________ **Date:** _________

## Vocabulary
[`from_shared: vocabulary` — the renderer formats the term–meaning pairs itself; never type a pipe-character table into a `text` field]

**You can use these sentence supports:**
- "The author uses ______ to show ______."
- "My claim is ______. One reason is ______."

---

[Tasks pulled ONE AT A TIME, each with its scaffold directly above it — per task N:
at most ONE scaffold block (Below only, R7 fade: Task 1's block may combine a primary +
secondary scaffold if genuinely different modes; Task 2 gets one lighter scaffold; Task 3+
gets none — the absence is intentional and silent), then
`{"type": "from_shared", "key": "tN", "label": "N"} followed by a workspace block`. Task text identical on all three
tiers; never re-typed. Writing space after each task is automatic — do not add answer
boxes for tasks.]
[Tier-only add-ons (e.g. Above "Go further" extension) as their own headed sections]

---

## If you finish early
[`from_shared: anchor_activity` — identical block on all three tiers]

## Reflect
[`from_shared: reflect_prompt` — identical question on all three tiers]
```

---

## Writing differentiation.json — ELA mapping

*Every path writes this into `differentiation.json` (5a); otherwise it decides content and which
page carries it, never layout.*

- `shared.subject`: `"ELA"`
- `shared.standard_code` / `shared.standard_text`: the CCSS-ELA standard, verbatim
- `shared.anchor_task`: the shared text + essential question
- `shared.t1`..`tN`: the core reading/writing tasks shared by ALL tiers, one task per key — faceted {teacher: "the difficulty and what to watch for, as a plain sentence", student: <the task>}
- Teacher document: differentiation plan, max 3 pages; student materials max 2 pages each
- **Copyright:** do NOT reproduce the source lesson's student-facing text verbatim — rewrite as original content.

---

Copyright 2026 Anthropic, PBC · Copyright 2026 Learning Commons · SPDX-License-Identifier: Apache-2.0
