# Learning Commons Knowledge Graph — call sequences (differentiation)

Used by `k12-lesson-differentiation` Step 2 **only when the LC Knowledge Graph connector is
available**. If it is not connected, skip this file entirely (SKILL.md Step 2 has the fallback).
Each section below is the call sequence for one subject. Calling the KG when connected is
mandatory; not calling it is a critical failure.

## Resolving the standard (all subjects)

Resolve the standard with `find_standard_statement`, passing `academicSubject` and `jurisdiction` (the U.S. state) when they're known:

- **A code is provided** (named in the source lesson or by the teacher): search by code — `find_standard_statement(code=<code>, academicSubject="<subject>")`. A code search matches both the code itself and everything beneath it (prefix match): a leaf like `3.NF.A.1` returns just that standard, while a parent like `2.OA` returns `2.OA` plus all `2.OA.*`. **If it returns nothing**, the code's format probably doesn't match the graph's — fall back to keyword search (below); its results come back with real `code` values that reveal the correct format, which you can use to retry the code search.
- **No code provided**: start with keyword search — `find_standard_statement(keywords=["<word or phrase>", "<word or phrase>", …], academicSubject="<subject>")`. `keywords` is a **list** of topic words/phrases; a standard matches if ANY of them appears in its description. Pick the best-matching standard from the returned `standards` array — its `code` can seed a follow-up code search for related standards (e.g. its parent prefix to pull the whole family).

When a returned standard has children, they come back in its `subStandards` array — use whichever is most relevant to the user's request, the standard itself or one of its sub-standards.

From the chosen standard, extract: the verbatim statement text, its `code`, and `caseIdentifierUUID` (store — required for all subsequent calls).

## Mathematics


**Call all three before drafting. Not calling when connected is a critical failure.**

Note any standard code the source lesson names — the resolution step searches by it when present.

After the standard resolves, the progression calls (both directions), misconceptions, and learning components all depend only on its `caseIdentifierUUID` — issue those four as one parallel batch, each with its full parameters as specified below. Step 5 runs on its own terms (its own lookup modes and teacher confirmation), untouched by the batch.

**Available tools:** `find_standard_statement`, `find_standards_progression_from_standard`, `find_misconceptions_for_standard`, `find_learning_components_from_standard`, `find_curriculum_lessons`, `find_materials_for_lesson`.

1. **Standard**: Resolve the standard per *Resolving the standard* above with
   `academicSubject="Mathematics"` and, when state is known from Step 0 state detection,
   `jurisdiction="<state>"` → verbatim statement text and `caseIdentifierUUID`.

   When jurisdiction is passed and the KG returns a state-specific standard, use that
   standard's code and text verbatim. Only use the CCSS fallback chain in math.md R3 if the teacher's state is not known or inferrable.

2. **Prerequisite and forward standard**: Call `find_standards_progression_from_standard(caseIdentifierUUID, direction="backward")` → extract the single primary prerequisite standard, verbatim — this grounds the Below tier. Call `find_standards_progression_from_standard(caseIdentifierUUID, direction="forward")` → extract the single primary forward standard, verbatim — this grounds the Above tier. Omitting either is a critical failure.

3. **Misconceptions**: Call `find_misconceptions_for_standard(caseIdentifierUUID, subject="Mathematics")` → extract the 3 most relevant misconceptions. For each, keep only the student behavior and the teacher move, rewritten in your own words. If no results, draft 3 from training knowledge.

4. **Learning components** (optional, for teacher plan): Call `find_learning_components_from_standard(caseIdentifierUUID)` → extract up to 5 sub-skill descriptions. Use to verify R2: all components must appear across all tiers.

5. **IM lesson materials** (only when BOTH conditions hold: IM is confirmed as the curriculum AND the teacher named the lesson — Scenario B3 — rather than uploading or linking it): Call `find_curriculum_lessons` with `author="Illustrative Mathematics"`. Use the mode that matches what the teacher provided:
   - **Teacher named by position** (e.g., "Grade 6, Unit 2, Lesson 3"): use `ordinalName="Grade N, Unit N, Lesson N"`. Expand abbreviations first.
   - **Teacher named by title**: use `lessonName="<content words from the title>"`. No grade/unit/lesson numbers.

   If multiple candidates return, echo `fullOrdinalName` and `lessonName` back to the teacher to confirm. Once confirmed, call `find_materials_for_lesson(lessonIdentifier, materialSource=["lesson", "activity"])` → extract: (a) activity names and sequence, (b) problem types and unknown positions addressed, (c) discourse moves. Use to ground tier task design in the actual lesson structure — do not reproduce student-facing text verbatim.

   If the teacher uploaded or linked the lesson (Scenarios B or B2), skip this step — lesson content is already available.

**Curriculum-terminology check (if not IM-confirmed):** Before proceeding, scan your working notes and verify they contain zero mentions of "Illustrative Mathematics," "IM," any MLR name (MLR 1–8), "Compare and Connect," "Stronger and Clearer Each Time," or any IM lesson/activity title. Remove any that remain — a teacher who has not confirmed IM must not receive IM-specific terminology in any tier document, the teacher plan, or chat (the same rule as SKILL.md's Copyright guardrail).

**If KG not connected:** proceed from best knowledge; add footer to teacher plan: *"Generated without the Learning Commons KG. Prerequisite grounding and misconceptions reflect general best practice."*

---

## ELA


**Call these tools before drafting. Not calling when connected is a critical failure.**

Note any standard code the source lesson names — the resolution step searches by it when present.

**CCSS strand detection:** CCSS ELA standards have distinct strands — Reading Literature (RL), Reading Informational (RI), Writing (W), Speaking and Listening (SL), and Language (L). Identify which strand the standard belongs to before calling the KG. This shapes how the differentiation is structured (e.g., the below-tier scaffold for a writing standard looks different than for a reading standard).

1. Resolve the standard per *Resolving the standard* above with
   `academicSubject="English Language Arts"` and, when state is known from Step 0 state
   detection, `jurisdiction="<state>"` → verbatim standard text, its `code`, and
   `caseIdentifierUUID`.

   When jurisdiction is passed and the KG returns a state-specific standard, use that
   standard's code and text verbatim.

2. `find_learning_components_from_standard(caseIdentifierUUID)` → up to 5 sub-skill descriptions. **Call this for K-2 standards only; for grades 3+, learning components are not yet available in the KG — skip this call and draft sub-skills from the standard statement.** Use sub-skills to verify R2: all learning components must remain in scope across all three tiers.

**ELA progressions:** `find_standards_progression_from_standard` does not return data for ELA standards — do not call it. Source prerequisite and forward standards from CCSS vertical alignment knowledge for the appropriate strand (e.g., the prior grade's parallel standard, the next grade's parallel standard). Add a footer note to the teacher plan: *"Standard text retrieved from the Learning Commons KG. Prerequisite and forward standard grounding reflects CCSS [strand] vertical alignment."*

**If KG not connected:** proceed from best knowledge; add footer to teacher plan: *"Generated without the Learning Commons KG. Standard text, prerequisite grounding, and learning components reflect general best practice."*

---

## Science


**Call all three before drafting. Not calling when connected is a critical failure.**

Note any NGSS Performance Expectation code the source lesson names — the resolution step searches by it when present.

**Available tools:** `find_standard_statement`, `find_curriculum_lessons`, `find_materials_for_lesson`.

Note: `find_learning_components_from_standard` and `find_standards_progression_from_standard` do **not** return data for science standards — do not call them.

1. **Standard**: Resolve the standard per *Resolving the standard* above with
   `academicSubject="Science"` and, when state is known from Step 0 state detection,
   `jurisdiction="<state>"`. Texas uses TEKS Science — pass `jurisdiction="Texas"` if the teacher's state is Texas. PE verbatim text + `caseIdentifierUUID`.

   When jurisdiction is passed and the KG returns a state-specific standard, use that
   standard's code and text verbatim.

2. **Find the source lesson in the KG** using `find_curriculum_lessons` with `author="OpenSciEd"`. This call serves double duty: it retrieves lesson context AND, for Scenario B3, it is how the lesson is identified in the first place (the teacher named it rather than uploading or linking it). Use exactly ONE mode per call:

   - **Curriculum position known** (teacher named the lesson by position — Scenario B3 — or unit/lesson number is visible in the uploaded/fetched lesson — e.g., "Science Grade 5, Unit 2, Lesson 3"): use `ordinalName="Science Grade 5, Unit 2, Lesson 3"`. Expand abbreviations before passing (G5 U2 L3 → Science Grade 5, Unit 2, Lesson 3). This is the most precise mode; prefer it when available.
   - **Title known but no position** (teacher named the lesson by title — Scenario B3 — or title is visible in the uploaded/fetched source): use `lessonName="<words from the lesson title>"`. Pass distinctive content words only — omit grade/unit/lesson numbers. Results come back best-match-first.
   - **Standard UUID only** (uploaded/fetched lesson with no recoverable position or title — not applicable for Scenario B3): use `caseIdentifierUUID=<uuid from step 1>`. Note: OpenSciEd lessons align to Multi-State (NGSS) standards only — a state-specific PE UUID with no exact crosswalk returns no results.

   If multiple candidates return, echo their `fullOrdinalName` and `lessonName` back to the teacher to confirm which lesson is meant before fetching materials. Once confirmed, call **`find_materials_for_lesson(lessonIdentifier)`** → extract: (a) anchoring phenomenon; (b) unit driving question; (c) this lesson's investigative phenomenon or question; (d) lesson position in the unit storyline; (e) which SEPs and CCCs are foregrounded; (f) any routines or activity structures used.

3. **Progression.** From the lesson materials or KG data, identify: (a) the prior-grade PE or DCI element that the below-level scaffold should route students *up from*; (b) the forward PE that the above-level extension should preview. Name both verbatim. Omitting either is a critical failure.

**If KG not connected:** proceed from best knowledge; add footer to teacher plan: *"Generated without the Learning Commons KG. PE grounding, OpenSciEd alignment, and progression reflect general best practice."*

---

## Social Studies


**Call all queries before drafting. Not calling when connected is a critical failure.**

Note any standard code the source lesson names — the resolution step searches by it when present.

1. **Standard**: Resolve the standard per *Resolving the standard* above with `academicSubject="Social Studies"` and `jurisdiction="<state>"` (required — `Multi-State` carries no Social Studies standards) → verbatim statement text, its `code`, and `caseIdentifierUUID` (store — required for all subsequent calls). Use statement text verbatim in all output.

**Note on standard progressions:** `find_standards_progression_from_standard` does not return data for social studies standards — do not call it. Source prerequisite and forward standards from state standards vertical alignment knowledge (e.g., adjacent grade standards in the same strand). Add a footer to the teacher plan: *"Standard text retrieved from the Learning Commons KG. Prerequisite and forward standard grounding reflects [state] standards vertical alignment."*

**If KG not connected:** proceed from best knowledge; add footer to teacher plan: *"Generated without the Learning Commons KG. Standard text, prerequisite grounding, and misconceptions reflect general best practice."*

→ **KG phase complete. Proceed immediately to Step 3.**

---

Copyright 2026 Anthropic, PBC · Copyright 2026 Learning Commons · SPDX-License-Identifier: Apache-2.0
