# Math — differentiation pedagogy

Loaded by `k12-lesson-differentiation` when the subject is **math**.

## Identify the source lesson and curriculum

**Detect IM use.** Before anything else, check whether the teacher is using Illustrative Mathematics. Look for signals anywhere in the conversation: explicit name ("IM", "Illustrative Mathematics", "IM 360"), IM-specific terminology (MLRs, cool-down, "Stronger and Clearer Each Time", launch-explore-discuss structure, IM unit or lesson references), or an uploaded IM teacher guide. If confirmed, treat as **IM-confirmed** throughout — use IM discourse language and structures in the teacher plan.

Then detect which scenario applies:

**Scenario A — Source lesson exists in the prior conversation**
If a lesson was produced or discussed earlier in this conversation, use it directly. Do NOT re-ask the teacher to share it.

**Scenario B — Teacher uploads a source lesson**
Read the file first. Confirm: grade level, subject, standard, learning objective, lesson structure. If the file is unreadable on first attempt, surface the error clearly and ask the teacher to re-share. Do NOT silently fabricate a lesson.

**Scenario B2 — Teacher links a source lesson by URL**
Fetch the URL and read its content first. Then confirm grade level, subject, standard, learning objective, and lesson structure exactly as in Scenario B. If the fetch fails or returns unusable content, surface the error clearly and ask the teacher to paste the lesson text or upload the file. Do NOT silently fabricate a lesson.

**Fetching the lesson completes Step 1 only — it does NOT replace standards grounding.** Continue to Step 2 — Ground in standards. Skipping Step 2 after a URL fetch is the same critical failure as skipping it for an uploaded lesson.

**Scenario C — No source lesson present**
Ask before proceeding:
> "Happy to differentiate. Do you have a specific lesson in mind? You can paste it, share a file, or tell me the grade + topic + standard and I'll work from that."

---

## Standards grounding

Follow **Step 2 — Ground in standards** in SKILL.md: if the Learning Commons Knowledge Graph
is connected, use the Math section of `references/learning-commons-kg.md`; if not,
proceed from best knowledge and add the disclaimer footer to the teacher plan.

## The differentiation rules

Apply all eight rules to every differentiated lesson.

### R1 — Output structure

**1 cohesive teacher-facing differentiation plan + 3 pure student-ready worksheets. NEVER 3 hybrid per-level lesson plans.**

The hybrid pattern — 3 per-level documents each mixing teacher notes and student problems — is a specific failure mode. The teacher plan covers all levels in one document; the worksheets are student-only.

### R2 — Standard scope preservation

**Every level addresses the original standard. Every standard element stays in play across all levels — including the hard cases.**

The standard's hardest case is exactly what below-level students most need to encounter with scaffolds, not the case to drop. Reducing the standard's cognitive scope for below-level students is not differentiation.

**Engagement must be preserved at the Below tier.** Do not assign interesting real-world problem contexts to At/Above and procedural drill to Below. The same scenario, the same hook — with different supports. This is both a rigor and equity requirement.

### R3 — Teach-up via named prerequisite

**Below-level scaffolds route students UP to grade-level work, grounded in a named prerequisite. Not "just easier."**

- ✓ "Below-level uses [visual model] to surface the [concept] from [prior standard]; students apply that representation to the grade-level problem."
- ✗ "Below-level uses simpler numbers / shorter text / fewer steps."

#### Standards framework detection

Before identifying the prerequisite, determine which framework the teacher's standard belongs to. Run the following fallback chain and stop at the first step that yields a result:

1. KG lookup — call find_standards_progression_from_standard with the teacher's standard code. If the KG returns a predecessor standard for the teacher's framework, use it verbatim. This is the preferred path regardless of whether the framework is CCSS, TEKS, or another state system.

2. **Partial match** — the closest Common Core prerequisite standard(s) plus their **learning components** (the standard broken into smaller sub-skills). The teacher's framework has no exact equivalent, so present the standard as a CCSS proxy, and use the learning components to pick the specific prior sub-skill the Below-tier scaffold builds from.
**Output rule for non-CCSS frameworks:** When the CCSS proxy path is taken, do not put CCSS
codes in the main teacher plan body. Use plain-language descriptions instead:
- In Differentiation Overview: "Below-tier scaffolds build from prior understanding of
  [concept description], the prerequisite for [grade-level concept]."
- In Grounded in prerequisite: "Prerequisite concept: [plain description] — aligns to
  [CCSS proxy code] as reference, used because TEKS progressions are not yet in the KG."
- Move the CCSS code to a single footnote at the bottom of the teacher plan: "* Prerequisite
  grounding uses CCSS [code] as the closest aligned standard for TEKS [teacher's code]."
A Texas teacher's plan should not contain CCSS codes in prominent positions.

3. **Concept-level fallback** — if no CCSS analog exists, describe the prerequisite as a concept in plain language: *"Prerequisite concept: [description] — specific standard not available for this state framework."*

The teacher plan's **Grounded in prerequisite** line must reflect which path was taken. Never leave this line blank or generic — a concept-level description is always achievable even when a standard code is not.

**Why prerequisites are non-negotiable in math.** Unlike ELA or science, where "same objective, different access" is often sufficient, math learning is compounding: a student without the prior-grade concept cannot make sense of the current one through scaffolding alone. The prerequisite gap is typically the actual obstacle, not the current-grade concept. Designing around prerequisite identification — as is appropriate for other subjects — would be a pedagogical compromise in math.

#### CRA entry point

| Tier | CRA entry point |
|---|---|
| Below | Concrete (manipulative or physical model) → Representational (diagram, visual model) |
| At | Representational → Abstract (symbolic, numeric) |
| Above | Abstract → Connection (generalization, structural insight, forward standard) |

### R4 — Below-level scaffolds

**Scaffolds support thinking without revealing answers. NEVER answer-revealing hints. NEVER keyword strategies.**

Failure modes:
- ❌ Keyword strategies ("Look for 'together' — that means combining") — undermines standards that test against shortcuts
- ❌ Algorithm pre-teaching before conceptual understanding
- ❌ Pre-filled templates leaving only the answer blank
- ❌ Multiple-choice when original task requires open production

Acceptable scaffolds:
- ✓ Sentence supports: "I know ____ and ____. The part I don't know is ____."
- ✓ Visual organizers matched to the mathematical concept (see table).
- ✓ Manipulative or concrete prompts bridging to the abstract task (CRA per R3)
- ✓ Word banks for vocabulary (not for choosing the answer)
- ✓ Reduced complexity with explicit transfer step: "Try with these first, then apply to the original problem."

#### Concept → primary visual model

| Math concept type | Primary visual model |
|---|---|
| Part-whole / additive reasoning | Tape diagram or part-whole diagram |
| Multiplicative / ratio / rate reasoning | Double number line or ratio table |
| Fractions as quantities on a number line | Number line |
| Area / multiplication structure | Area model or array |
| Proportional relationships / linear functions | Table of values or coordinate graph |
| Algebraic structure / equation reasoning | Equation balance model or variable representation |
| Geometric relationships | Labeled diagram with annotated parts |

#### Scaffold density cap

**Cap embedded scaffolds at 1–2 per problem.**

| Type | Counts toward cap? |
|---|:-:|
| Embedded — printed on every problem (organizer, sentence support, hint text) | YES |
| Header-level — vocabulary box, sentence supports at top of worksheet | NO |
| Teacher-side — manipulatives on request, conferring prompts | NO |

Pick a primary scaffold first. Only add a second if it contributes a genuinely different mode. If the second does the same cognitive work as the primary, drop it.

### R5 — Required pedagogical infrastructure

**Every differentiated lesson must include all four:**

| Section | What it is | Where |
|---|---|---|
| **Formative check** | Tiered exit ticket or mid-lesson prompt. Not "monitor students." | Teacher plan + per-level worksheet |
| **Anchor activity** | Standard-aligned task for early finishers. Not busywork. Written student-facing in `shared.anchor_activity` and printed on every worksheet — an anchor activity that exists only as a plan description is a failure. | Teacher plan + all three worksheets |
| **Flexible-grouping language** | Tier assignments tied to THIS lesson's evidence, explicitly revisable after the formative check. Not static ability tracks. | Teacher plan |
| **Per-level misconception notes** | Error pattern + teacher prompt + small-group signal. KG-sourced when available. | Teacher plan |

**Every worksheet ends with one open-ended reflective prompt, on all three tiers** — e.g., "Explain your thinking," "What strategy did you use and why?" Not optional for any tier. Store it as `shared.reflect_prompt` and name it in each tier's **Worksheet tasks** line in the teacher plan — a printed task the plan never mentions is a failure. (Rubric R3.)

### R6 — Invisible modifications

**Same story / same context / same core problem across levels. Only the supports differ.**

What can differ: scaffolds on the worksheet; teacher conferring supports; extension prompt depth.

What must NOT differ: the problem context; the core question; the structural challenge the standard targets.

**Do not announce scaffold removals to students.** If a scaffold appears on Problem 1 but not Problem 3, its absence is silent — no label, aside, or comment (e.g., no "(No organizer this time)" or "Try it without the diagram"). The scaffold simply does not appear; students encounter the problem on its own terms.

Same numbers by default. Numbers may change for Below only if mathematical structure is fully preserved — do not eliminate the key challenge (e.g., do not convert fractions to whole numbers).

### R7 — Within-level progressive scaffolding

**Each worksheet sequences problems with progressive cognitive demand.**

#### Below-level fade pattern

| Problem | Embedded scaffolds | Pattern |
|---|:-:|---|
| Problem 1 | Up to 2 | Scaffolded |
| Problem 2 | Up to 1 | Guided |
| Problem 3+ | 0 embedded | Independent |
| Exit ticket | 0–1 | Mastery check |

#### Above-level extension quality test

Every above-level extension must answer: **what new thinking does this require that the at-level student isn't already doing?**

| Type | What it requires |
|---|---|
| New cognitive operation | At-level applies; above-level analyzes, evaluates, or creates (Bloom/DOK shift) |
| Structural insight | Generalization, equivalence, or inverse relationship the at-level treats as a single instance |
| Forward-standard preview | A real conceptual element from a higher-grade standard — not just notation or vocabulary |
| Open generative task | Student writes a problem, designs a counterexample, or constructs an argument from scratch |

Reject if: notation swap only, more of the same, or restatement.

### R8 — Scope and defaults

**If tier scope is not specified, ask ONE combined question:**

> "I'll differentiate this into below / at / above grade-level tiers — are those the right three? And any specific learner needs I should know about? If not, I'll apply UDL defaults (sentence stems and vocabulary support across all tiers)."

**Defaults applied silently:**
- Tiers: below / at / above
- UDL features: sentence stems and vocabulary glossary in **all three** student worksheets (not Below only — rubric O5)
- Scope: full lesson including exit ticket

**FA follow-up prompt — ask after generating the default plan:**

> "Do you have any exit ticket results, diagnostic scores, or notes on where students got stuck — for example, whether they understood the concept but lost the procedure, or seemed confused about what the concept means?"

This prompt fires *after* the tiered plan is delivered, not before. In math, FA data can change which scaffold type is appropriate (conceptual vs. procedural), not just refine an existing approach — the highest-stakes follow-up of any subject. Even informal teacher observation ("they froze when I showed them the area model") is useful signal for targeting the prerequisite warm-up.

---

### Document content — teacher plan (`id: teacher_plan`) — max 3 pages

**Length budget: ~1,200 words rendered (the 3-page cap in practice).** Tighten the tier
sections and overview before touching the closers (Flexible Grouping, Why this works, Next
Steps) — the most common overrun is a Worksheet tasks line that restates worksheet content
instead of naming it. **"Why this works (1)" and "Why this works (2)" are required and cannot
be dropped to meet the length budget — cut tier section prose first.**

The outline below defines the content and order of the teacher plan document's `sections`:
each `##` heading becomes one section, its body becomes that section's blocks (use
`from_shared` blocks for the standard, misconceptions, and exit ticket; `labeled` blocks for
the bold fields).

```markdown
# Differentiation Plan: [Lesson Title]

**Standard:** [verbatim]  **Grade:** [X]  **Duration:** [X min]  **Curriculum:** [IM / General]
*Learner needs: [If no specific needs were provided: "UDL defaults applied — sentence supports and vocabulary support across all tiers." If learner needs were specified, describe them here instead.]*

## Learning Objective
[Same objective across all tiers — preserved from source lesson]

## Differentiation Overview
[1 short paragraph, ≤3 sentences: approach, prerequisite named by code + short gist,
forward standard named by code + short gist. Never paste full standard text here — the
target standard is already verbatim in the header. Use KG-returned state standard (preferred when state is known and KG has it), CCSS proxy with reference in footnote, or concept-level fallback.]

## Tier Design
[ONE `table` block — never three labeled paragraph stacks. Columns: Below (Group A) / At (Group B) / Above (Group C).
Rows (a cell may be "—" where a field doesn't apply to that tier):
- **Grounded in** — Below: prerequisite by code + gist (or "CCSS proxy: [code]" / "Prerequisite
  concept: [description]" per whichever R3 path applied). Above: forward standard by code +
  gist. At: "—".
- **Scaffolds / extension** — fragments, ≤25 words per cell: Below scaffolds in play; At
  supports; Above extension + which R7 quality type it meets.
- **Conferring move** — one specific prompt per tier.
- **Worksheet tasks** — ≤40 words per cell, written LAST: read that tier's FINAL worksheet
  document's blocks top-to-bottom and name every printed task in order — problems by number
  with their printed scaffolds (e.g. "P1 (tape diagram + frame), P2 (frame), P3"), every
  tier-only add-on or extension sub-part by its printed heading, exit ticket, "If you finish
  early" anchor task, Reflect prompt. List items; don't restate their text. Name nothing
  unprinted — no "on request" supports, no planned organizer the worksheet dropped. Never
  copy another tier's cell.]

[Then ONE `callout` (note style): misconception watch — pattern + teacher prompt, ≤2
sentences per tier that needs one. Never bury these in the table or a paragraph.]

## Formative Check
[Two required elements:
1. **Mid-lesson checkpoint:** A specific check during work time — name the trigger or artifact (e.g., "After P2, scan whiteboards: if fewer than half show a correct representation, pause and remodel with a tape diagram before P3"). 'Circulate and observe' does not pass.
2. **Exit ticket with explicit sort criteria:** State what a student must produce or demonstrate to land in each bucket for THIS lesson, e.g.: "Got it — [e.g., solves a parallel problem and explains strategy in a sentence] / Almost there — [e.g., correct answer but no explanation or one step missing] / Needs re-teaching — [e.g., cannot set up the representation independently]." Generic bucket labels without lesson-specific criteria do not pass.]

## Anchor Activity
[`from_shared: anchor_activity` — the same student-facing task printed on every worksheet — plus one teacher-only line: when to deploy it and why it requires mathematical reasoning]

## Flexible Grouping
[One bullet per tier, ≤15 words each: the placement signal for that tier.]
[Then ONE sentence: evidence basis (e.g., "Placed based on prior exit ticket on [standard]"
or "Default profile applied — no diagnostic data available").]
*Groups are revisable — revisit after the formative check.*

## Why this works (1)
[One specific tier design choice + reasoning]

## Why this works (2)
[A second specific tier design choice + reasoning]

## Next Steps
**Got it (exit ticket passes):** [connect to forward standard or upcoming lesson]
**Almost there:** [targeted small-group or conferring move — specific gap to address]
**Needs re-teaching:** [specific reteach strategy or Tier 2/3 flag if gap is persistent]

```

### Document content — worksheets (`id: worksheet_group_a` / `worksheet_group_b` / `worksheet_group_c`)

No teacher notes, look-fors, or rationale. All three include: vocabulary glossary + sentence
frames + the "If you finish early" anchor task + open-ended reflective prompt (rubric O5 —
UDL across all tiers) — all pulled from `shared` so they are identical across tiers by
construction. The outline below defines each worksheet document's `sections`:

```markdown
# [Group A / Group B / Group C] — [Lesson Title]

**Name:** _________________ **Date:** _________

## Vocabulary
[`from_shared: vocabulary` — the renderer formats the term–meaning pairs itself; never type a pipe-character table into a `text` field]

**You can use these sentence supports:**
- "I know ____ and ____. The part I don't know is ____."
- "My strategy was ______ because ______."

---

[Problems pulled ONE AT A TIME, each with its scaffold directly above it — per problem N:
at most ONE scaffold block (Below only, "For Problem N — ...", per R4/R7 fade), then
`{"type": "from_shared", "key": "tN", "label": "N"} followed by a workspace block`. Problem text identical on all
three tiers; never re-typed. Work space after each problem is automatic — do not add
answer boxes for problems.]
[Tier-only add-ons (e.g. Above "Go further" extension) as their own headed sections]

---

## If you finish early
[`from_shared: anchor_activity` — identical block on all three tiers]

## Reflect
[`from_shared: reflect_prompt` — identical question on all three tiers]
```

---

## Writing differentiation.json — math mapping

*Every path writes this into `differentiation.json` (5a); otherwise it decides content and which
page carries it, never layout.*

- `shared.subject`: `"Mathematics"`
- `shared.standard_code` / `shared.standard_text`: the CCSS-M standard, verbatim
- `shared.anchor_task`: the shared problem context / hook
- `shared.t1`..`tN`: the core problem set shared by ALL tiers, one task per key — faceted {teacher: "the difficulty and what to watch for, as a plain sentence", student: <the problem>}
- Teacher document: differentiation plan, max 3 pages; worksheets max 2 pages each
- **Copyright:** do NOT reproduce Illustrative Mathematics (IM) student-facing text verbatim — problem contexts, activity narratives, and cool-down prompts from IM materials must be rewritten as original content.

---

Copyright 2026 Anthropic, PBC · Copyright 2026 Learning Commons · SPDX-License-Identifier: Apache-2.0
