# Science — differentiation pedagogy

Loaded by `k12-lesson-differentiation` when the subject is **science**.

## Identify the source lesson

Three scenarios — detect which applies:

**Scenario A — Source lesson exists in the prior conversation**
If a lesson was produced or discussed earlier in this conversation, use it directly. Do NOT re-ask the teacher to share it.

**Scenario B — Teacher uploads a source lesson**
Read the file first. Confirm: grade level, Performance Expectation (PE), anchoring phenomenon, lesson structure and phases, which SEP(s) and CCC(s) are foregrounded. If the file is unreadable on first attempt, surface the error clearly and ask the teacher to re-share. Do NOT silently fabricate a lesson.

**Scenario B2 — Teacher links a source lesson by URL**
Fetch the URL and read its content first. Then confirm grade level, Performance Expectation (PE), anchoring phenomenon, lesson structure and phases, and foregrounded SEP(s)/CCC(s) exactly as in Scenario B. If the fetch fails or returns unusable content, surface the error clearly and ask the teacher to paste the lesson text or upload the file. Do NOT silently fabricate a lesson.

**Fetching the lesson completes Step 1 only — it does NOT replace standards grounding.** Continue to Step 2 — Ground in standards. Skipping Step 2 after a URL fetch is the same critical failure as skipping it for an uploaded lesson.

**Scenario C — No source lesson present**
Ask before proceeding:
> "Happy to differentiate. Do you have a specific lesson in mind? You can paste it, share a file, or tell me the grade + topic + standard and I'll work from that."

**Detect OpenSciEd use.** OpenSciEd is confirmed when either:
1. The teacher explicitly says so: "OpenSciEd," "OSE," "we use OpenSciEd"
2. The uploaded source lesson contains OSE structural markers:
   - Driving Question Board (DQB) references
   - Scientists Circle or consensus model activities
   - "What are we figuring out?" framing in the objective

**Teacher's explicit statement wins over signal from provided lesson.** If the teacher says "I use
OpenSciEd" and the provided lesson has any curriculum branding, treat as OSE-confirmed.

---

## Standards grounding

Follow **Step 2 — Ground in standards** in SKILL.md: if the Learning Commons Knowledge Graph
is connected, use the Science section of `references/learning-commons-kg.md`; if not,
proceed from best knowledge and add the disclaimer footer to the teacher plan.

**State-aware standards:** When state is known from Step 0, pass relevant jurisdiction in KG call.


## The differentiation rules

Apply all eight rules to every differentiated lesson.

### R1 — Output structure

**1 integrated teacher-facing lesson plan + 3 pure student-ready worksheets. NEVER 3 separate per-level lesson plans.**

The lesson plan is a single document the teacher can use instead of (or alongside) the source lesson. Organized by lesson phase. Phases where all students work together (Launch Phenomenon, Sensemaking Discussion, Synthesis) are written once. Phases where students work independently (Investigation, explanation/CER task) show all three tiers in stacked labeled blocks.

Do not produce 3 documents that each mix teacher notes and student tasks.

### R2 — Three-dimensional scope preservation

**Every tier addresses the original PE. Every SEP, CCC, and DCI element must appear in all tiers — including the hard cases.**

For states other than Texas, all three NGSS dimensions are non-negotiable:
- **SEP**: the same foregrounded practice(s) appear in every tier's task (e.g., if the lesson foregrounds "Constructing Explanations," every tier constructs an explanation)
- **CCC**: the same crosscutting concept lens is applied in every tier
- **DCI**: the same disciplinary core idea is the content target for all tiers

Reducing cognitive scope for below-level students — removing a dimension, replacing investigation with a reading, or simplifying the phenomenon — is not differentiation.

**Engagement must be preserved at the Below tier.** Do not give At/Above tiers interesting open-ended investigations and give Below tier a structured worksheet while others do science. All tiers investigate the same phenomenon — with different supports, not different tasks.

### R3 — Teach up via the Observation → Representation → Explanation progression

**Below-level scaffolds route students UP to grade-level explanation, not around it. Not "just simpler tasks."**

| Tier | Entry point in the O→R→E progression |
|---|---|
| Below | Observation → Representation (structured, with supports), then into Explanation with scaffolded CER frame |
| At | Representation → Explanation (standard CER) |
| Above | Explanation → Extension (generalization, counter-phenomenon, quantification, engineering application) |

**Below-level scaffolds must:**
- Help students access and make sense of their observations (structured observation prompts, annotated diagrams)
- Provide a scaffold for moving from observation to a data representation (guided data table, partial model template to populate)
- Support construction of a CER with a sentence support — NOT provide the explanation itself

**The sensemaking conflict is non-negotiable.** Do not smooth over the cognitive conflict between prior conception and observation for below-level students — help them name it: *"I thought ____ but I observed ____. Now I think ____."*

**Identifying the conceptual prerequisite:**
Use the DCI code from the PE. NGSS DCI progressions are explicit — the same core idea appears at K–2, 3–5, 6–8, and 9–12 at increasing sophistication. Identify what conceptual model students at the prior grade band built for this DCI and use that as the below-level scaffold's bridge. Name it in the Three-Dimensional Map as the prerequisite. This is typically a within- or adjacent-grade-band conceptual dependency, not a cascading cross-grade chain.

- ✓ "Below-level uses [prior grade band's model of energy transfer]; students apply that representation to explain the new phenomenon."
- ✗ "Below-level gets an easier version of the investigation."

### R4 — Below-level scaffolds

**The goal is to preserve productive struggle through sensemaking, not eliminate it. Scaffolds support students through the inquiry, not around it. NEVER route below-level students away from the investigation.**

Failure modes to avoid:

- ❌ Pre-telling the explanation before students investigate.
- ❌ Removing investigation for below-level students — giving them a reading or video while other students investigate.
- ❌ Simplifying the phenomenon — all tiers observe the same phenomenon.
- ❌ Keyword strategies: "Look for the word 'heat' — that means energy transfer."
- ❌ Answer-revealing support stations.
- ❌ Literacy-only scaffolding as a substitute for science practice scaffolding.

Acceptable scaffolds:

- ✓ **Guiding/analysis questions** that sequence observation → connection → meaning: *"What changed? What stayed the same? What do you think caused that?"*
- ✓ **Sentence supports for CER**: *"I claim ____. My evidence is ____. This supports my claim because ____."*
- ✓ **Partial model templates** — a structured diagram students populate, not a completed diagram they label.
- ✓ **Vocabulary support** — word banks or brief glossaries at the top of the task (header-level). Include everyday-language definition.
- ✓ **Structured observation sheet** with explicit prompts (*"Draw what you see. Label any changes. Circle anything unexpected."*)
- ✓ **Guided data table** with column headers and units pre-filled — students fill in observations, not the interpretation.
- ✓ **Prior knowledge activation** — *"Remember when we figured out [prior concept]? How might that help explain what you're seeing now?"*

#### Scaffold density cap

**Cap embedded scaffolds at 1–2 per task. DO NOT EXCEED.**

| Type | Counts toward cap? |
|---|:-:|
| Embedded — printed on every problem or task (organizer, sentence support, hint text) | YES |
| Header-level features — vocabulary box, CER frame at top of worksheet | NO |
| Teacher-side tools — support stations available on request, conferring prompts | NO |

Pick a primary scaffold first. Only add a second if it contributes a genuinely different mode. If the second covers the same cognitive ground, drop it.

### R5 — Required pedagogical infrastructure

**Every differentiated science lesson must include all five. Embedded inline within the lesson plan.**

| Element | What it is | Where in lesson plan |
|---|---|---|
| **Formative check** | Concrete mid-lesson or end-of-lesson prompt — exit ticket or CER check. Not "circulate and observe." | Inline in the phase where it occurs |
| **Anchor activity** | A standard-aligned extension for early finishers. Not busywork — must require the foregrounded SEP. Written student-facing in `shared.anchor_activity` and printed on every worksheet — an anchor activity that exists only as a plan description is a failure. | End of lesson plan + all three worksheets |
| **Flexible-grouping language** | Tier assignments tied to THIS lesson's evidence; revisable during lesson based on the formative check. | Compact callout box in lesson header |
| **Per-level misconception notes** | Common science misconceptions at each level + teacher conferring move + signal for small group. | Inline callout within each tiered activity block — max 2 sentences per level |
| **Sensemaking conflict prompt** | A prompt that explicitly surfaces the tension between prior conception and observation. | Embedded in the Investigation or CER task |

**If OSE-confirmed, three additional elements are non-negotiable across all tiers:**
- **Consensus model** — all tiers contribute to and revise the class consensus model. Below: partial model template. At: blank model. Above: extend the model to account for an additional case.
- **Driving question board** — all tiers add to and reference the DQB.
- **CER structure** — consistent across tiers; only the frame support differs (Below: sentence support. At: prompt only. Above: counter-argument + rebuttal added.)

In addition: **each student worksheet ends with one reflective prompt, present on all three tiers:** *"What are you still wondering about?"* Store it as `shared.reflect_prompt` and name it in each tier's **Worksheet tasks** line in the lesson plan — a printed task the plan never mentions is a failure.

### R6 — Invisible modifications

**Same phenomenon, same investigation, same core explanation task across levels. Only the supports differ.**

All tiers observe the same phenomenon. All tiers investigate with the same materials and procedure. In the integrated lesson plan, the shared investigation and phenomenon appear once under "ALL STUDENTS." The tier blocks show only what differs — scaffolds, conferring prompts, extension.

Do not restate the full investigation text in every tier block — reference it and describe only what differs.

**Do not announce scaffold removals to students.** If a structured observation sheet is used in Task 1 but not Task 3, its absence is silent — no label, aside, or comment (e.g., no "(No template this time)" or "Try it without the frame"). The scaffold simply does not appear; students encounter the task on its own terms.

Numbers, data sets, and material quantities should be identical across tiers by default. May be adjusted for Below only if the investigative structure is fully preserved.

### R7 — Within-level progressive scaffolding

**Each level's worksheet sequences tasks with progressive cognitive demand.**

#### Below-level fade pattern

| Task | Embedded scaffolds | Pattern |
|---|:-:|---|
| Observation task | Up to 2 | Structured |
| Representation task | Up to 1 | Guided |
| CER task | 0–1 embedded (frame at header level OK) | Productive struggle |
| Reflection prompt | 0 | Independent |

#### Above-level extension quality test

Every above-level extension must answer: **what new thinking does this require that the at-level student isn't already doing?**

A real extension requires at least one of:
- **Engineering application**: design a solution using the science concept
- **Counter-phenomenon or anomalous case**: a situation where the phenomenon behaves differently, requiring generalization
- **Quantification**: connect the qualitative explanation to a mathematical relationship (grades 3+)
- **Forward PE preview**: the next NGSS PE in the DCI progression — conceptual element, not just vocabulary
- **Scientific argumentation**: evaluate a competing explanation, find evidence to challenge their own claim, or write a rebuttal
- **Societal/ethical dimension**: how does this phenomenon connect to a real-world problem or decision? (grades 6–12)

Reject if: more of the same investigation, a longer worksheet, or a notation swap only.

### R8 — Scope and defaults

**If tier scope is not specified, ask ONE combined question before generating:**

> "I'll differentiate this into below / at / above grade-level tiers — are those the right three? And any specific learner needs I should know about (ELL levels, IEP goal areas)? If not, I'll apply UDL defaults (sentence supports and vocabulary support across all tiers)."

If scope is already specified, apply defaults silently and proceed.

**Defaults applied silently when not specified:**
- Tiers: below / at / above
- UDL features: CER sentence supports and vocabulary glossary in **all three** student worksheets (not Below only — rubric O5)
- Scope: full lesson (all phases + exit ticket / CER task)
- OSE structure: applied if OSE-confirmed; not applied otherwise

**When no formative assessment data is available**, default to this below-level profile:
- Has observational access to the phenomenon but cannot yet name the mechanism — perceptual access without explanatory language
- Likely holds at least one common misconception for this DCI; the sensemaking conflict frame (*"I thought ____ but I observed ____"*) is the primary scaffold
- Can produce an observation but needs structure to connect it to a model or CER independently
- The proximate conceptual prerequisite (identified per R3) may not be secure

Design default below-level scaffolding accordingly: structured observation prompts → misconception-surfacing sentence support → CER frame. Do not pre-scaffold the explanation content.

If the inferred gap is wider than one within-band conceptual step, add a flag to the Next Steps block that Tier 2/3 support may be needed beyond lesson-level differentiation.

After generating the default tiered plan, prompt the teacher: *"Do you have any notes from the last lesson — observation notes, CER samples, or exit ticket results — that could tell me which misconception is active, or whether students could access the phenomenon but struggled to explain it?"* This can replace the assumed misconception with a confirmed one and clarify whether students are stuck at the observation→representation step or the representation→explanation step, shifting where the scaffold focuses. FA data rarely inverts the default approach in science but meaningfully sharpens it.

---

### Document content — integrated lesson plan (`id: teacher_plan`) — max 5 pages

Organized by phase. Reproduce the source lesson's phase structure (e.g., Launch Phenomenon → Investigation → Sensemaking Discussion → Explanation Task → Synthesis → Exit Ticket). Do not invent phases not present in the source.

The outline below defines the content and order of this document's `sections`: each `##`
heading becomes one section, its body becomes that section's blocks (use `from_shared` blocks
for the PE, misconceptions, and exit ticket; `phase_header` blocks for phases; `labeled` blocks
for the bold fields).

**Length budget: ~2,000 words rendered (the 5-page cap in practice).** Tighten the phase and
tier sections before touching the closers (Why this works, Next Steps) — the most common
overrun is a Worksheet tasks line that restates worksheet content instead of naming it.
**"Why this works (1)" and "Why this works (2)" are required and cannot be dropped to meet the
length budget — cut phase or tier section prose first.**

```markdown
# Differentiated Lesson Plan: [Lesson Title]

**PE:** [verbatim]  **Grade:** [X]  **Duration:** [X min]
**Anchoring Phenomenon:** [one sentence]
*Learner needs: [If no specific needs were provided: "UDL defaults applied — CER sentence supports and vocabulary support across all tiers." If learner needs were specified, describe them here instead.]*

## Learning Objective
[One statement covering all tiers. For OSE-confirmed: "Students will figure out [DCI element] by using [SEP] to make sense of [phenomenon]."]

## Three-Dimensional Map
- **SEP(s):** [name + ≤10-word gist — the PE is already quoted verbatim in the header]
- **CCC(s):** [name + ≤10-word gist]
- **DCI:** [brief]
- **Conceptual prerequisite:** [code + ≤10-word gist] — grounds Below scaffolds
- **Forward PE:** [code + ≤10-word gist] — grounds Above extension

(Density rule applies: the PE appears verbatim exactly once, in the header. Never re-paste
full standard text in this map — code + gist only.)

## Tier Grouping
[One bullet per tier, ≤15 words each: the placement signal for that tier.]
[Then ONE sentence: evidence basis ("Based on prior CER exit ticket on [PE]" or "Default
profile applied — no FA data available").]
*Tier assignments are revisable — revisit after the formative check.*

---

## [Phase Name — whole class]
[Teacher facilitation moves, key questions, what NOT to do. For OSE-confirmed: consensus model update move + DQB reference.]

## [Phase Name — tiered activity]
**ALL STUDENTS:** [shared setup — same phenomenon, same materials; ONE sentence]

[ONE `table` block — never three labeled paragraph stacks. Columns: Below (Group A) / At (Group B) / Above (Group C).
Two rows:
- **Students do** — ≤25 words per cell, fragments not sentences: the task path and the
  scaffolds in play (plus the extension prompt in the Above cell).
- **Worksheet tasks** — ≤40 words per cell, written LAST: read that tier's FINAL worksheet
  document's blocks top-to-bottom and name every printed task in order — investigation/CER
  tasks by name with their printed scaffolds (e.g. "Observation sheet (structured), CER
  paragraph (frame)"), every tier-only add-on or extension sub-part by its printed heading,
  exit ticket, "If you finish early" anchor task, Reflect prompt. List items; don't restate
  their text. Name nothing unprinted — no "on request" supports, no planned organizer the
  worksheet dropped. Never copy another tier's cell.]

[Then ONE `callout` (note style): misconception watch + conferring move — one sentence per
tier that needs one, ≤2 sentences per level. Never bury these inside the table cells or a
paragraph.]

## Formative Check
[Two required elements:
1. **Mid-lesson checkpoint:** A specific check during the investigation or sense-making phase — name the trigger or artifact (e.g., "After the observation table is complete, scan three notebooks: if students are describing observations without connecting to the phenomenon, pause and use the CCC prompt before the CER task"). 'Circulate and observe' does not pass.
2. **Exit ticket with explicit sort criteria:** State what a student must produce or demonstrate for THIS lesson's PE, e.g.: "Got it — [e.g., writes a CER that names the specific mechanism and cites data from the investigation] / Almost there — [e.g., claim and evidence present but reasoning does not connect to the DCI] / Needs re-teaching — [e.g., cannot state a claim from the data without prompting]." Generic bucket labels without lesson-specific criteria do not pass.]

## Anchor Activity
[`from_shared: anchor_activity` — the same student-facing task printed on every worksheet — plus one teacher-only line: when to deploy it; must require the foregrounded SEP]

## Why this works (1)
[One specific tier design choice + reasoning]

## Why this works (2)
[A second specific tier design choice + reasoning]

## Next Steps
**Got it (exit ticket passes):** [connect to forward standard or upcoming lesson]
**Almost there:** [targeted small-group or conferring move — specific gap to address]
**Needs re-teaching:** [specific reteach strategy or Tier 2/3 flag if gap is persistent]

```

### Document content — worksheets (`id: worksheet_group_a` / `worksheet_group_b` / `worksheet_group_c`)

No teacher notes, look-fors, or rationale in any worksheet. Vocabulary, CER sentence supports,
the "If you finish early" anchor task, and the reflective prompt are pulled from `shared` so
they are identical across tiers by construction.

On the printed page, never label anything "CER" or "sensemaking" — those are teacher terms
(see `references/output.md`, Student-facing language). Organizer labels read *Claim / Evidence /
Reasoning*; the sensemaking frame is introduced as *"Check your thinking"*.

| Level | Worksheet features |
|---|---|
| Below | Same phenomenon and investigation as At. Scaffolds embedded per R4 with fade pattern per R7. Structured observation sheet, partial model template, CER sentence support at header level. |
| At | Source worksheet preserved or lightly reformatted. Standard CER prompt. |
| Above | Same investigation + extension prompt per R7. CER + counter-argument / rebuttal prompt. |

```markdown
# [Group A / Group B / Group C] — [Lesson Title]

**Name:** _________________ **Date:** _________

## Vocabulary
[`from_shared: vocabulary` — the renderer formats the term–meaning pairs itself; never type a pipe-character table into a `text` field]

**You can use these sentence supports:**
- "I claim ____. My evidence is ____. This supports my claim because ____."
- "I thought ____ but I observed ____. Now I think ____."

---

[Tasks pulled ONE AT A TIME, each with its scaffold directly above it — per task N: at most
ONE scaffold block (Below only, "For Task N — ...", per R4/R7 fade), then
`{"type": "from_shared", "key": "tN", "label": "N"} followed by a workspace block`. Investigation/CER task text
identical on all three tiers; never re-typed. Writing space after each task is automatic —
do not add answer boxes for tasks.]
[Tier-only add-ons (e.g. Above "Go further" extension) as their own headed sections]

---

## If you finish early
[`from_shared: anchor_activity` — identical block on all three tiers]

## Reflect
[`from_shared: reflect_prompt` — "What are you still wondering about?"]
```

---

## Writing differentiation.json — science mapping

*Every path writes this into `differentiation.json` (5a); otherwise it decides content and which
page carries it, never layout.*

- `shared.subject`: `"Science"`
- `shared.standard_code` / `shared.standard_text`: the Performance Expectation, verbatim
- `shared.anchor_task`: the anchoring phenomenon
- `shared.t1`..`tN`: the investigation and CER tasks shared by ALL tiers, one task per key — faceted {teacher: "the difficulty and what to watch for, as a plain sentence", student: <the task>}
- `shared.sentence_frames`: CER frames as plain text with blanks sized for handwriting, placed with the task's writing space
- Teacher document: **integrated differentiated lesson plan** (organized by phase), max 5 pages; worksheets max 2 pages each
- **Copyright:** do NOT reproduce OpenSciEd (OSE) student-facing text verbatim — this applies to investigation instructions, phenomenon descriptions, and CER prompts drawn from OSE materials.

---

Copyright 2026 Anthropic, PBC · Copyright 2026 Learning Commons · SPDX-License-Identifier: Apache-2.0
