# Social Studies — differentiation pedagogy

Loaded by `k12-lesson-differentiation` when the subject is **social studies**.

## Identify the source lesson

**State identification.** Social studies standards are state-specific. If the teacher names a state (or one is established earlier in the conversation), anchor to it: use the state-specific standards framework (e.g., California HSS Framework, Texas TEKS, New York Passport to Social Studies) as the primary content scope reference. If the teacher does not name a state and it is not inferrable, ask.

**C3 Framework note.** The C3 Framework is an *inquiry design* framework, not a standards document. Use C3 for instructional design principles (inquiry arc, sourcing, argumentation, civic action) but defer to state standards for what students must know and be able to do. If the teacher references C3 directly, use its inquiry arc to structure the lesson's tasks — but anchor content scope to the state standard.

Then detect which scenario applies:

**Scenario A — Source lesson exists in the prior conversation**
If a lesson was produced or discussed earlier in this conversation, use it directly. Do NOT re-ask the teacher to share it.


**Scenario B — Teacher uploads a source lesson**
Read the file first. Confirm: grade level, subject (history / civics / geography / economics),
standard, learning objective, lesson structure. **Also extract the state** from the standard
code if present (TEKS 113.xx → Texas; California HSS/CCSS → California; MA Curriculum
Framework → Massachusetts; etc.). Store as state — do not ask the teacher if it can be
inferred from the standard code.


**Scenario B2 — Teacher links a source lesson by URL**
Fetch the URL and read its content first. Then confirm grade level, subject (history / civics / geography / economics), standard, learning objective, and lesson structure exactly as in Scenario B. If the fetch fails or returns unusable content, surface the error clearly and ask the teacher to paste the lesson text or upload the file. Do NOT silently fabricate a lesson.

**Fetching the lesson completes Step 1 only — it does NOT replace standards grounding.** Continue to Step 2 — Ground in standards. Skipping Step 2 after a URL fetch is the same critical failure as skipping it for an uploaded lesson.

**Scenario C — No source lesson present**
Ask before proceeding (include state if state is also unknown):
> "Happy to differentiate. Do you have a specific lesson in mind? You can paste it, share a file, or tell me the grade + topic + standard and I'll work from that."

---

## Standards grounding

Follow **Step 2 — Ground in standards** in SKILL.md: if the Learning Commons Knowledge Graph
is connected, use the Social Studies section of `references/learning-commons-kg.md`; if not,
proceed from best knowledge and add the disclaimer footer to the teacher plan.

## The differentiation rules

Apply all eight rules to every differentiated lesson.

### R1 — Output structure

**1 cohesive teacher-facing differentiation plan + 3 pure student-ready worksheets. NEVER 3 hybrid per-level lesson plans.**

The hybrid pattern — 3 per-level documents each mixing teacher notes and student content — is a specific failure mode. The teacher plan covers all levels in one document; the worksheets are student-only.

### R2 — Standard scope preservation

**Every level addresses the original standard. Every standard element stays in play across all levels — including the hard cases.**

The standard's hardest cognitive demand is exactly what below-level students most need to encounter with scaffolds, not the element to drop. Common failure modes:
- ❌ Replacing a corroboration task (compare two sources) with a single-source task for below-level students — not differentiation, just a different assignment.
- ❌ Removing the essential question from below-level work.
- ❌ Replacing argumentation with identification for below-level students.

**Engagement must be preserved at the Below tier.** Do not assign rich primary sources or compelling essential questions to At/Above and worksheet drills to Below. All tiers engage the same essential question and source context — with different supports, not different tasks.

### R3 — Teach-up via prerequisites

**Below-level scaffolds route students UP to grade-level work, grounded in the two default SS prerequisites. Not "just easier."**

- ✓ "Below-level uses a guided annotation frame (SOAPS) scaffolding the sourcing routine; students apply it to the same grade-level source task."
- ✗ "Below-level uses a shorter text / simpler vocabulary / fewer sources."

**The two SS prerequisites.** Unlike math, the KG does not provide explicit prerequisite mappings for social studies standards. The two prerequisites that apply to nearly every SS lesson are stable defaults:

1. **Content vocabulary.** The specific terms needed to access the lesson's sources and tasks are the primary gate. Extract the 4–6 key terms from the lesson's source material itself — these become the word bank. Vocabulary is a prerequisite gate, not just a UDL feature; it belongs here even though R8 also requires it as a UDL default across all tiers.

2. **Sourcing as a taught routine.** Sourcing (who produced this, why, and under what conditions?) is the foundational disciplinary skill — the prerequisite for contextualization and corroboration. Treat it as a *taught routine*, not an assumed capacity. Disciplinary thinking skills do not follow a strict grade-level progression; the question is whether the routine has been explicitly taught, not which grade introduced it. Default to a guided annotation frame (SOAPS or HAPP) as the primary below-level scaffold unless the teacher confirms sourcing is established practice in the class.

When the teacher confirms sourcing is established, shift the below-level scaffold toward contextualization support. When the lesson targets corroboration, treat sourcing + contextualization as the prerequisite baseline and scaffold from there.

#### Source complexity entry point

| Tier | Entry point |
|---|---|
| Below | Concrete / Visual — photograph, map, artifact, or heavily annotated short excerpt; 1 source; scaffolded analysis frame |
| At | Representational / Textual — leveled text or lightly annotated primary source; 1–2 sources; structured questions |
| Above | Abstract / Argumentative — full primary source(s) or complex secondary text; 2–3 sources; open synthesis or argument task |

### R4 — Below-level scaffolds

**The goal is to preserve productive struggle, not eliminate it — scaffolds support thinking without revealing answers or collapsing the historical/civic reasoning the standard requires.**

Failure modes to avoid:

- ❌ Single-cause simplification: reducing complex historical causation to one factor for below-level students. Oversimplification is not a scaffold — it undermines the disciplinary thinking the standard requires.
- ❌ Answer-embedded questions: framing questions so the historical interpretation is revealed in the question itself.
- ❌ Fill-in-the-blank narratives where students only insert pre-given facts.
- ❌ Presentism framing: simplifying historical context by using modern values without scaffolding historical context.
- ❌ Multiple-choice sourcing when the standard requires open analysis or argument.

Acceptable scaffolds:

- ✓ Sentence supports for historical/civic analysis: "This source shows ___ because ___. This matters because ___."
- ✓ Guided annotation frames (e.g., SOAPS: Source, Occasion, Audience, Purpose, Subject; or HAPP: Historical context, Audience, Purpose, Point of view) — pre-structured with prompts, not pre-filled answers.
- ✓ Tiered texts: same topic and essential question, different reading complexity. Same questions across all tiers.
- ✓ Visual primary sources (photographs, maps, political cartoons) as concrete entry points before transitioning to text-based sources.
- ✓ Word banks for discipline-specific vocabulary (not for choosing the argument or answer). Note: word banks appear on all tiers by default per R8 UDL — do not restrict them to Below only.
- ✓ Graphic organizers matched to the thinking type (see table below).
- ✓ Reduced source set with an explicit transfer step: "Analyze this one source first, then apply the same thinking to the second source."

#### Concept → primary scaffold

| Social studies thinking type | Primary scaffold |
|---|---|
| Chronological reasoning / sequence | Annotated timeline or cause-effect chain organizer |
| Primary source analysis | Guided annotation frame (SOAPS or HAPP) |
| Geographic / spatial reasoning | Labeled map with structured guiding questions |
| Civic argument / claim-based reasoning | CER (Claim-Evidence-Reasoning) frame |
| Economic decision-making / trade-offs | Cost-benefit or scarcity organizer |
| Multiple perspectives / point of view | Two-column perspective organizer |
| Comparative / synthesis | T-chart or evidence synthesis matrix |

Pick the **primary scaffold** based on the disciplinary thinking type, not the grade level. If the thinking type spans categories, pick the scaffold for the harder lift for below-level students.

The test: does the scaffold leave the disciplinary thinking to the student, or does it perform that thinking for the student? If the latter, it is not a scaffold.

#### Scaffold density cap

**Cap embedded scaffolds at 1–2 per task. DO NOT EXCEED.**

| Type | Counts toward cap? |
|---|:-:|
| Embedded — printed directly on the task (organizer, sentence support, annotation prompt) | YES |
| Header-level features — vocabulary box, sentence supports at top of worksheet | NO |
| Teacher-side tools — tiered texts available on request, conferring prompts | NO |

**Pick a primary scaffold first.** Only add a second if it contributes a genuinely different mode. If the second asks the student to do the same cognitive work, drop it.

### R5 — Required pedagogical infrastructure

**Every differentiated lesson must include all four:**

| Section | What it is | Where |
|---|---|---|
| **Formative check** | Concrete mid-lesson or end-of-lesson prompt to gauge readiness — a tiered exit ticket counts. Not "monitor students." | Teacher plan + per-level worksheet |
| **Anchor activity** | Standard-aligned task for early finishers — e.g., an additional source to analyze, a "so what?" extension question, or a connection to a current event. Not busywork. Written student-facing in `shared.anchor_activity` and printed on every worksheet — an anchor activity that exists only as a plan description is a failure. | Teacher plan + all three worksheets |
| **Flexible-grouping language** | Tier assignments tied to THIS lesson's evidence, explicitly revisable based on what the formative check reveals. Not static ability tracks. | Teacher plan |
| **Per-level misconception notes** | Common disciplinary errors specific to each level + teacher prompt + signal for pulling a small group. KG-sourced when available, drafted otherwise. | Teacher plan |

In addition: **each student worksheet ends with one open-ended or reflective prompt, present on all three tiers** — e.g., "What questions does this source raise for you?", "Whose perspective is missing from these sources?", "How does this connect to something happening today?" This is not optional for any tier. Store it as `shared.reflect_prompt` and name it in each tier's **Worksheet tasks** line in the teacher plan — a printed task the plan never mentions is a failure.

### R6 — Invisible modifications

**Same essential question / same source context / same core task across levels where pedagogically possible. Only the supports differ.**

What can differ: reading complexity of the text provided; scaffolds on the worksheet; optional teacher-provided supports during conferring; the extension or reflection prompt.

What should NOT differ: the essential question being investigated; the type of disciplinary thinking required (do not downgrade the thinking type for below-level); the historical/geographic/civic phenomenon under study.

**Do not announce scaffold removals to students.** If a scaffold appears in Task 1 but not Task 3, its absence is silent — no label, aside, or comment (e.g., no "(No annotation frame this time)" or "Try it without the organizer"). The scaffold simply does not appear; students encounter the task on its own terms.

Use the same primary source(s) across tiers by default. Source complexity may be adjusted for Below (e.g., an annotated excerpt vs. the full document) only if the core analytical task is fully preserved.

### R7 — Within-level progressive scaffolding

**Each level's worksheet sequences tasks with progressive cognitive demand.**

#### Below-level fade pattern

| Task | Embedded scaffolds | Pattern |
|---|:-:|---|
| Task 1 | Up to 2 | Scaffolded |
| Task 2 | Up to 1 | Guided |
| Task 3+ | 0 embedded | Independent |
| Exit ticket | 0–1 | Mastery check |

The goal is a true fade (2 → 1 → 0), not cosmetic variation across uniformly-dense tasks.

#### Above-level extension quality test

Every above-level extension must answer: **what new disciplinary thinking does this require that the at-level student isn't already doing?**

A real extension requires at least one of:

| Type | What it requires |
|---|---|
| New cognitive operation | At-level sources/describes; above-level corroborates, evaluates, or constructs an argument. (Bloom / Webb DOK shift.) |
| Historiographic or disciplinary insight | Surfaces a scholarly debate, interpretive tension, or methodological question — not just "what happened" but "how do we know." |
| Forward-standard preview | A real analytical demand from the forward-progression standard — not just its vocabulary. |
| Open generative task | Student produces something new: historical argument, counterargument, civic proposal, map with a claim. |

Reject if: more sources covering the same argument, notation or vocabulary swap only, or restatement.

### R8 — Scope and defaults

**If tier scope is not specified, ask ONE combined question before generating:**

> "I'll differentiate this into below / at / above grade-level tiers — are those the right three? And any specific learner needs I should know about (ELL students, IEP accommodations, reading levels)? If not, I'll apply UDL defaults (sentence stems and vocabulary support across all tiers)."

If scope is already specified, apply defaults silently and proceed.

**Defaults applied silently when not specified:**
- Tiers: below / at / above
- UDL features: sentence stems and vocabulary glossary in **all three** student worksheets (not Below only — rubric O5)
- Scope: full lesson (all phases + exit ticket)
- Number of levels: 3
- **Tier profiles (no FA data):** Below — content vocabulary gaps likely; sourcing routine not yet internalized; scaffold with guided annotation frame + word bank. At — core vocabulary mostly in place; applies sourcing and contextualization with prompting. Above — handles grade-level text independently; applies sourcing and contextualization with some independence; ready for corroboration or multi-source tasks.
- **FA follow-up prompt.** After generating the default tiered plan, ask: *"Do you have any recent signals about where students are — a vocabulary check, a prior sourcing task, or exit ticket results?"* Social studies FA data mainly helps confirm which of the two default barriers (vocabulary vs. sourcing routine) to weight more heavily — it rarely changes the scaffold type entirely. Treat this as a useful refinement, not a required input.

---

### Document content — teacher plan (`id: teacher_plan`) — max 3 pages

**Length budget: ~1,200 words rendered (the 3-page cap in practice).** Tighten the tier
sections and overview before touching the closers (Flexible Grouping, Why this works, Next
Steps) — the most common overrun is a Worksheet tasks line that restates worksheet content
instead of naming it. **"Why this works (1)" and "Why this works (2)" are required and cannot
be dropped to meet the length budget — cut tier section prose first.**

The outline below defines the content and order of the teacher plan document's `sections`:
each `##` heading becomes one section, its body becomes that section's blocks (use
`from_shared` blocks for the standard, misconceptions, and exit ticket; `labeled` blocks for
the bold fields).

```markdown
# Differentiation Plan: [Lesson Title]

**Standard:** [verbatim]  **Grade:** [X]  **State:** [X]  **Duration:** [X min]  **Discipline:** [history / civics / geography / economics]
*Learner needs: [If no specific needs were provided: "UDL defaults applied — sentence supports and vocabulary support across all tiers." If learner needs were specified, describe them here instead.]*

## Learning Objective
[Same objective across all tiers — preserved from source lesson]

## Differentiation Overview
[1 short paragraph, ≤3 sentences: approach, source complexity entry point, primary scaffold
type, essential question preserved across tiers. Standards by code + ≤10-word gist — the
target standard is already verbatim in the header.]

## Tier Design
[ONE `table` block — never three labeled paragraph stacks. Columns: Below (Group A) / At (Group B) / Above (Group C).
Rows (a cell may be "—" where a field doesn't apply to that tier):
- **Entry point / grounding** — Below: the 4–6 key vocabulary terms addressed + sourcing
  routine status (scaffolded via [annotation frame type] or established). Above: forward
  standard by code + ≤10-word gist from [state] vertical alignment. At: "—".
- **Scaffolds / extension** — fragments, ≤25 words per cell: Below scaffolds in play; At
  supports; Above extension + which R7 quality type it meets.
- **Conferring move** — one specific prompt per tier.
- **Worksheet tasks** — ≤40 words per cell, written LAST: read that tier's FINAL worksheet
  document's blocks top-to-bottom and name every printed task in order — tasks by name with
  their printed scaffolds (e.g. "Source A read (annotation guide), Sourcing organizer, Claim
  paragraph"), every tier-only add-on or extension sub-part by its printed heading, exit
  ticket, "If you finish early" anchor task, Reflect prompt. List items; don't restate their
  text. Name nothing unprinted — no "on request" supports, no planned organizer the
  worksheet dropped. Never copy another tier's cell.]

[Then ONE `callout` (note style): misconception watch — pattern + teacher prompt, ≤2
sentences per tier that needs one.]

## Formative Check
[Two required elements:
1. **Mid-lesson checkpoint:** A specific check during sourcing or analysis work — name the trigger or artifact (e.g., "After students complete the sourcing organizer, collect and scan: if fewer than half identified the author's purpose, pause and model the HAPP frame with a think-aloud before the claim paragraph"). 'Circulate and observe' does not pass.
2. **Exit ticket with explicit sort criteria:** State what a student must produce or demonstrate for THIS lesson's standard, e.g.: "Got it — [e.g., states a claim and cites two sources with sourcing reasoning] / Almost there — [e.g., states a claim and cites evidence but sourcing reasoning is missing or generic] / Needs re-teaching — [e.g., cannot state a claim independently or cites without attribution]." Generic bucket labels without lesson-specific criteria do not pass.]

## Anchor Activity
[`from_shared: anchor_activity` — the same student-facing task printed on every worksheet — plus one teacher-only line: when to deploy it and why it requires disciplinary reasoning]

## Flexible Grouping
[Current tier assignments, the evidence or basis for placement (e.g., "Placed based on prior sourcing task / exit ticket on [standard]" or "Default profile applied — no diagnostic data available"), and an explicit statement that groups are revisable after the formative check]

## Why this works (1)
[One specific tier design choice + reasoning]

## Why this works (2)
[A second specific tier design choice + reasoning]

## Next Steps
**Got it (exit ticket passes):** [connect to forward standard or upcoming lesson]
**Almost there:** [targeted small-group or conferring move — specific gap to address]
**Needs re-teaching:** [specific reteach strategy or Tier 2/3 flag if gap is persistent]

```

### Document content — worksheets (`id: worksheet_group_a` / `worksheet_group_b` / `worksheet_group_c`)

No teacher notes, look-fors, or rationale in any worksheet. All three include: vocabulary
glossary + sentence stems + the "If you finish early" anchor task + open-ended reflective
prompt (rubric O5 — UDL across all tiers) — all pulled from `shared` so they are identical
across tiers by construction.

```markdown
# [Group A / Group B / Group C] — [Lesson Title]

**Name:** _________________ **Date:** _________

## Vocabulary
[`from_shared: vocabulary` — the renderer formats the term–meaning pairs itself; never type a pipe-character table into a `text` field]

**You can use these sentence supports:**
- "This source shows ___ because ___. This matters because ___."
- "My strategy was ______ because ______."

---

[Tasks pulled ONE AT A TIME, each with its scaffold directly above it — per task N: at most
ONE scaffold block (Below only, "For Task N — ...", per R4/R7 fade), then
`{"type": "from_shared", "key": "tN", "label": "N"} followed by a workspace block`. Source-analysis task text
identical on all three tiers; never re-typed. Writing space after each task is automatic —
do not add answer boxes for tasks.]
[Tier-only add-ons (e.g. Above "Go further" extension) as their own headed sections]

---

## If you finish early
[`from_shared: anchor_activity` — identical block on all three tiers]

## Reflect
[`from_shared: reflect_prompt` — identical question on all three tiers]
```

---

## Writing differentiation.json — social studies mapping

*Every path writes this into `differentiation.json` (5a); otherwise it decides content and which
page carries it, never layout.*

- `shared.subject`: `"Social Studies"`
- `shared.standard_code` / `shared.standard_text`: the C3 or state standard, verbatim
- `shared.anchor_task`: the essential/compelling question
- `shared.t1`..`tN`: the source analysis tasks shared by ALL tiers, one task per key — faceted {teacher: "the difficulty and what to watch for, as a plain sentence", student: <the task>}
- Teacher document: differentiation plan, max 3 pages; worksheets max 2 pages each
- **Copyright:** do NOT reproduce primary source text or curriculum source-set descriptions verbatim — provide citations and pointers only; student-facing analysis tasks must be original.

---

Copyright 2026 Anthropic, PBC · Copyright 2026 Learning Commons · SPDX-License-Identifier: Apache-2.0
