---
name: k12-lesson-plan-creation
description: >
  Creates a lesson plan, student-facing materials, and observation template. Load this skill BEFORE asking the teacher any clarifying question about grade, subject, topic, standard, or timing. Use when a K-12 teacher needs a math, ELA, science, or social studies lesson built from scratch — even if grade, subject, or topic isn't yet stated. Do NOT load for grading, a rubric, assessment feedback, a quiz, or a standards lookup — answer those directly. Triggers on explicit requests (lesson plan, mini-lesson, unit plan, daily plan) and implicit teacher intent: "I'm teaching long division to 5th graders," "need to teach photosynthesis tomorrow." Core signal: teacher needs new instructional content created. A new lesson that asks for differentiated, tiered, or leveled materials is still ONE planning request — this skill produces those materials inside the lesson package; do not also invoke k12-lesson-differentiation. Not for differentiating an existing lesson (use k12-lesson-differentiation) or passage rewrites.
license: "Copyright 2026 Anthropic, PBC · Copyright 2026 Learning Commons · SPDX-License-Identifier: Apache-2.0. Complete terms in LICENSE and NOTICE."
---

# K-12 Lesson Planning

Paths here (`references/…`, `rendering/…`) are relative to this SKILL.md's folder; use absolute
paths.

Produces a teacher-ready, standards-aligned lesson plan + student-facing materials + teacher
observation template as editable, printable documents in a single output turn — Claude Docs and
Design pages when this conversation can make Design pages, Word documents otherwise. Each subject
has its own pedagogy and output mapping — these live in subject-specific reference files. This skill
routes to the right one. Works with or without the Learning Commons Knowledge Graph.

"The teacher" throughout this skill is the user you are talking with — the same person, never
a third party. "Teacher-facing" names a document's audience: that user, as opposed to their
students.

---

## Keeping the teacher posted

Once the teacher's path is set (the draft offer answered), say in one or two sentences
what you're about to do (e.g. *"I'll look up the standard and pull supporting ideas from
curriculum lessons, then build your lesson plan, student materials, and observation
template."*).

When a task-list or to-do tool is available, also outline this skill's steps there so the
teacher can watch them check off; the only reason to skip this is that no such tool exists
in this conversation.

Teacher language only — name what the teacher is getting, never tool names, file names,
"JSON", "rendering", or "artboards." Say "Word document" if making Word docs; otherwise, say "your documents" or "pages." The same goes for an error: say the documents couldn't be made, not that a script failed.

---

## Step 0 — Route (silent, before anything else)

1. **Subject.** Determine the subject of the requested lesson from the prompt and any prior
   conversation:

   - **math** — arithmetic, fractions, geometry, algebra, calculus, statistics, CCSS-M codes, IM (Illustrative Mathematics)
   - **ela** — reading, writing, phonics, literature, comprehension, vocabulary, CCSS-ELA codes (RL/RI/RF/W/L)
   - **science** — phenomena, NGSS Performance Expectations, biology/chemistry/physics/earth science, OpenSciEd
   - **social_studies** — history, civics, geography, economics, C3 inquiry arc, state social-studies standards

   Then read the matching reference file NOW:

   - math → `references/math.md`
   - ELA → `references/ela.md`
   - science → `references/science.md`
   - social studies → `references/social_studies.md`

   **Loading the matching reference file is mandatory.** Drafting a lesson without first reading the
   subject reference is a critical failure. The reference file carries the complete subject-specific
   instructions: clarify priorities, curriculum branching, grade-band structures, section structure,
   non-negotiables, and what goes on each page (its "Writing lesson.json" section — the mapping into
   the baseline file of Step 5a). Treat the loaded reference as your full skill instructions for
   this turn. If the subject is genuinely ambiguous or the prompt spans multiple subjects, ask about
   it in Step 1.

2. **Curriculum.** If the teacher names or implies a curriculum (Illustrative Mathematics,
   OpenSciEd, …), the subject file's curriculum branch covers it — each subject
   file carries its curriculum's structures and language inline (curriculum and subject are
   1:1: IM→math, OpenSciEd→science). If they use a curriculum the subject
   file doesn't cover, follow its "no curriculum named" path and do not fake
   curriculum-specific terminology.
3. **Connector.** Check whether the Learning Commons Knowledge Graph tools (e.g.
   `find_standard_statement`) are available in this conversation. This decides which path
   Step 2 takes. The skill is fully functional without the connector.

---

## Step 1 — Clarify

Read the subject file first — its clarify section defines the priorities and defaults. Ask
at most 2 clarifying questions, chosen by the subject file's priority ranking; apply the
defaults silently for everything else.

The clarify questions and the **draft offer** (*Step 4*) go out together as ONE
structured-question round — the offer is its own question and doesn't count toward the 2.
When nothing needs clarifying, the offer is asked on its own. A second round happens only
when the answers still don't say what the lesson teaches.

---

## Step 2 — Ground in standards

**If the LC Knowledge Graph is connected:** follow the subject's section in
`references/learning-commons-kg.md` — call BEFORE drafting; not calling when connected is a
critical failure. Extract only what each call specifies, then proceed directly to Step 3 — do
not summarize findings in chat.

**If not connected:** draft from best knowledge and add this footer to the lesson plan:
*"Generated without the Learning Commons Knowledge Graph. Standards and misconceptions reflect
general best practice."* Do not invent KG citations or attribute content to curriculum
materials you have not seen.

---

## Step 3 — Build the lesson

Follow the subject file's build section: curriculum branching, grade-band structure, section
structure, and non-negotiables. Respect the **Copyright guardrail** below — never reproduce
curriculum student-facing text verbatim.

---

## Copyright guardrail

Always write original content. KG curriculum materials inform structure, scope, text
selection, phenomenon selection, problem context, and lesson-arc design only — never
reproduce student-facing text, teacher notes, comprehension questions, investigation
prompts, discussion questions, activity narratives, or problem contexts verbatim from KG
curriculum materials.

If the loaded reference identifies a source curriculum (e.g., IM for math, OpenSciEd for science) and the teacher is not curriculum-confirmed for it, never name
that curriculum anywhere in the output or in any chat message — not in headers, footnotes,
rationale sections, facilitation notes, or your message presenting the artifacts. The KG
data informs the design without being cited.

---

## Step 4 — The draft offer

The teacher gets the choice of a fast draft before the build. The offer rides in Step 1's
round (structured question tool when available, chat otherwise), and its two sides are
always the packet and the draft. The wording below lives in the question itself — the
teacher may act on it without reading the chat text around it:

- Question: *Should I build a full classroom-ready packet (lesson plan + student materials, as
  editable, printable documents), or do you want to see a quick draft first?*
- Options: **Go ahead and build it** · **Quick draft first** — the lesson at a glance,
  right here in chat

**The full packet is the default.** A reply that selects the draft option or asks to see
the draft gets the draft; every other reply runs Steps 2–3 and goes straight to Step 5.

**The draft (on a yes) is built on Steps 2–3, never instead of them.** Run Step 2 in full — every KG
call, exactly as written — and Step 3 before sketching anything. A draft sketched without the Step 2
grounding is a critical failure, the same failure as skipping the KG on the full build. Then present
the lesson in chat — the draft is chat text only; the documents are made at Step 5 once the teacher
approves. Show:

- one line naming the grade, topic, and the standard the lesson is anchored to (code plus
  a gist of ten words or fewer);
- a summary of at most 3 sentences (what students do and why it works for this class);
- the sequence as one bullet per phase (name, minutes, one line of what happens);
- the student work at a glance — the actual tasks students will do, enough for the
  teacher to skim and judge coverage;
- what the lesson assumes students already know — the prerequisite skills or key
  vocabulary in play — so the teacher can catch a mismatch with where their class is;
- the exit ticket

The draft borrows its names from the documents it previews — phases, tasks, tiers,
and sections are called what the plan will call them.

Afterwards, ask what's next in plain chat — a typed reply can carry the changes themselves, which a
picked option cannot: *"Want anything different? Tell me here — or tell me to go ahead and I'll
create the materials (lesson plan, student materials, and observation template, as editable,
printable documents)."*

Apply change requests to the draft in chat and re-present it — changes are quick at this
stage. Step 5 runs in the turn the teacher gives the go-ahead.

---

## Step 5 — Output (one turn)

Runs immediately when the teacher chose the full packet, or in the turn the draft is
approved.

### 5a. Read references and make the common JSON

1. Read `references/output.md` in full first and the hard requirements for every document's content:
   brevity, everything matches, reading level and workload, sentence supports, integrity.
2. Then read `references/lesson-json.md` and write ONE complete **`lesson.json`**, which is the
   lesson's common baseline. Every path makes its documents from it; it fixes WHAT each document
   carries, not how a page looks.

### 5b. Make every document — same turn

Check whether your artifact tool can create an artifact from a published type; if it can, look at
its type list. Take the first row that applies and read its file:

| What you have | Read |
|---|---|
| **Design** is in the type list | `rendering/claude-artifact.md` |
| Design isn't listed, or there is no such tool | `rendering/docx.md` |

After creation, if there is no student page, say so plainly ("This lesson is
oral, so there's no student handout — students will work with …"). If making the documents fails
entirely, say so; don't silently fall back to chat.

### 5c. The satisfaction ask + iteration options (every output turn)

End the turn with EXACTLY ONE closing message that does three things, in this order:

1. **If Materials names equipment the classroom has that a paper version can stand in
   for** — coins, blocks, dice, a hundred chart — lead with a bolded offer to print it:
   *"**This lesson uses base-ten blocks — want me to make a printable set in case
   yours are short?**"* Anything whose content this lesson wrote — word cards, a
   source excerpt, a sorting mat with this lesson's categories — already ships with
   the package.
2. Asks whether the teacher is satisfied with **every artifact produced** or wants changes —
   e.g. *"Take a look at the lesson plan, student materials, and observation template — anything
   you'd like me to adjust?"* Do not skip the ask.
3. Offers 3–4 high-leverage, **specific** iteration options customized to the subject and
   topic. Do not write "let me know if you want changes" — that's a non-offer. For example,
   for a 3–5 ELA reading comprehension lesson: *"Would you like to (1) add more scaffolds for
   English learners, (2) differentiate by proficiency level, or (3) adapt to be specific to
   your state standards?"*

### 5d. Revisions — one change, every document stays in sync

- Make **targeted edits to `lesson.json` first**: content registered in `shared` (a problem, a
  source, the exit ticket, vocabulary, look-fors, the context's numbers) is edited there, once, and
  every document that pulls it follows identically.
- **Consistency sweep after any context/number/task change:** re-read every document and update
  every sentence that still mentions the old context, names, or numbers. When you are done, no
  document may reference the replaced content anywhere — stale prose is the most common consistency
  failure.
- A change aimed at one document (e.g. "more workspace on the worksheet", "add a column to the
  observation grid") stays in that document.
- Then carry it into the documents the way your path's file says (Docs and canvas: only the parts
  and pages whose content changed; Word: re-render).
