# ELA — lesson pedagogy

Loaded by `k12-lesson-plan-creation` when the subject is **ELA**.

## Clarify

Before asking anything, assess the following from all available conversation signals:

**1. State detection:** Scan the conversation for any state signal — teacher mentions a state name, uses state-specific codes (TEKS, SOL, OAS, CA-CCSS, etc.), or says "I teach in [state]." If found, store as state = [state name] and pass it as jurisdiction in the KG standard lookup. Update the default standard framework to match.

**2. Grade band.** Determine from grade level which band applies:
- **K–2**: foundational literacy — phonics/decoding OR read-aloud/comprehension (infer from standard; RF standards = phonics lesson; RL/RI standards = comprehension lesson)
- **3–5**: transitional comprehension
- **6–8**: literary and rhetorical analysis
- **9–12**: sophisticated analysis and argument

**3. Anchor text.** Note whether the teacher has specified a text. If not, select one from training knowledge appropriate to the grade and standard — or draw from the KG lesson-materials call (see learning-commons-kg.md). Flag your own selection in Section 1 as [suggested].

The anchor text's Materials line says where the text comes from, so the teacher can put
it in front of students. Public-domain text ships with the package. Copyrighted text
is cited — title, author, date, source — and the teacher provides copies; say so in chat
as well. Include a URL only after confirming it resolves; otherwise the citation stands
on its own. Example: *"Ain't I a Woman?" — Sojourner Truth, 1851 — public domain, ships
on the student page; full text: https://www.nps.gov/articles/sojourner-truth.htm
(confirmed).*

When key information is missing, ask. Priority: (1) grade level if missing, (2) topic or text if missing, (3) lesson type for K–2 if standard doesn't clarify, (4) state if not inferrable. Infer everything else. Defaults applied silently: 45–60 min (K–2: allow 45 min), universal access design, CCSS (overridden by the detected state's framework when State Detection finds one).

---

## Standards grounding

Follow **Step 2 — Ground in standards** in SKILL.md: if the Learning Commons Knowledge Graph
is connected, use the ELA section of `references/learning-commons-kg.md`; if not,
proceed from best knowledge and add the disclaimer footer.

## Build the lesson

**For all lessons**
Include at least one visual scaffold that appears concretely on the student page — a
`fill_table` organizer or an annotation key — registered in `shared`
and pulled via `from_shared` so the same scaffold
appears in the lesson plan with the teacher-facing rationale beside it.

Be sure that overall timing and timing for each section is realistic - do not overload the lesson.

---

### Grade band — apply before drafting

Grade band is the primary structural branch. Determine from grade level and apply the matching structure.

---

#### K–2: Foundational Literacy

Determine lesson type from the target standard:
- **RF standards** (Foundational Skills) → **Lesson Type A: Phonics/Decoding**
- **RL/RI standards** (Reading Literature / Informational) → **Lesson Type B: Comprehension via Read-Aloud**

Both types share a brief phonics review warm-up; they differ in primary focus.

**Lesson Type A — Phonics/Decoding (RF standards)**

Student-page word work is set in big type a child points to and reads — never as paragraph runs of
words (Word path: a `display: "large"` table). Word lists for a pattern contain only that pattern
plus graphemes already taught; read each word aloud to confirm every letter behaves as taught. The
exit ticket has the child read 3–4 target-pattern words aloud to the teacher (include one contrast
word, e.g. short-a among a_e); dictation words are spoken by the teacher and never printed on the
child's ticket.

Match the lesson's scope to the request: a single-pattern introduction ("a lesson on
magic-e") is a focused 30–40 minute lesson — warm-up on the prerequisite sound, teach the
pattern, guided practice, independent practice, exit ticket — covering ONE pattern (a_e
alone, with the others as later lessons). When the teacher names a whole category
("r-controlled vowels"), the lesson covers the category's distinct sounds — ar, or, and
er/ir/ur treated as one sound, since they are. The full block below is for when the teacher asks
for their complete literacy block.

The cited standard matches the skill taught: a hearing/blending lesson (oral, no print)
cites the phonological-awareness standard family (e.g. RF.2), a decoding/spelling lesson
cites phonics (RF.3) — a lesson whose scope says "oral identification only" never carries a
decode-words standard.

Full literacy block (60–80 min, when the teacher asks for their whole block): a typical arc
is Phonological Awareness (oral only, no print) → Phonics (explicit phoneme-grapheme mapping;
decode and spell together; real and nonsense words) → Decodable Practice (connected text
using only patterns already taught plus known high-frequency words) → Read-Aloud (complex,
content-rich text — nonfiction at least half the time; oral text-dependent questions) →
Vocabulary & Discussion (2 Tier 2 words) → Shared Writing (co-construct 1–2 sentences) →
Exit Ticket (one word-reading item + one word-spelling item on the target pattern).

**Lesson Type B — Comprehension via Read-Aloud (RL/RI standards)**

A typical arc: Phonics Warm-Up (5 min, brief review) → Read-Aloud (teacher reads the anchor
text aloud, stopping at planned points for oral text-dependent questions) → Text-Dependent
Discussion (oral think-pair-share; questions progress from general understanding → key
details → vocabulary → simple inference; every student responds) → Vocabulary (2 Tier 2
words with definition, context, examples) → Shared Writing (co-construct a written response
using the target words) → Exit Ticket (one oral or simple written comprehension question).

**Non-negotiables for K–2:** no three-cueing (no picture, context, or first-letter guessing
to identify words); decodable text for phonics practice, not leveled or predictable text;
read-aloud is instructional — complex, content-rich text chosen deliberately.

---

#### Grades 3–5: Transitional Comprehension

A typical arc — scale it to the request: Launch (activate prior knowledge with one focused
prompt; let students grapple with the text fresh) → Close Reading (anchor text at grade-level
complexity, no leveling; first read for gist, second read with an assigned annotation
purpose) → Discussion (all students write before speaking — Think-Write-Pair-Share; questions
progress from general understanding → key details → vocabulary/structure → author's craft) →
Vocabulary (2 Tier 2 words with text context; students use them in the writing task) →
Writing Task (text-dependent: "Using evidence from paragraphs ___ and ___, explain how the
author shows…"; opinion in grades 3–4, argument with evidence in grade 5) → Exit Ticket (one
text-dependent question requiring inference or craft analysis).

**Non-negotiables for 3–5:** complex text for all students — scaffold access through
re-reading, discussion, and vocabulary, never an easier substitute; text-dependent questions
only; write before speaking in every discussion.

---

#### Grades 6–8: Literary and Rhetorical Analysis

A typical arc — scale it to the request: Launch (compelling question; brief unshared
quick-write students revisit at the end) → Close Reading (annotate with an assigned
analytical lens — claim development, craft moves, evidence for the central idea; partner
annotation comparison) → Structured Discussion (Think-Write-Pair-Share into whole-class
discussion moving from literal comprehension to analysis; fishbowl or Socratic Seminar for
grade 8 or strong groups; debrief discussion quality, not just content) → Vocabulary & Craft
(1–2 Tier 2 words plus one craft focus — students analyze effect, not just identify) →
Writing Task (claim + evidence + reasoning; model the structure in 6–7; counterclaim by
grade 8) → Formative Check (return to the Launch quick-write: how has your thinking
changed, and what evidence would you cite now?).

**Non-negotiables for 6–8:** analysis, not summary — the task requires an arguable claim the
text must be cited to support; pair a literary text with an informational source where
possible; counterclaim in argument by grade 8.

---

#### Grades 9–12: Rhetorical Sophistication and Sustained Argument

A typical arc — scale it to the request: Launch (a precise, genuinely arguable question;
students write independently, no discussion yet) → Close Reading (annotate for a specific
analytical lens; multiple reads with different purposes if the passage is short; keep the
complexity — it's the point) → Academic Discussion (student-to-student; teacher probes, does
not direct; Socratic Seminar references specific passages by line; debrief content and
discussion quality) → Craft & Language (one precision craft move; students analyze effect and
intent) → Writing Task (sustained analytical or argumentative response: arguable claim +
textual evidence + analysis; counterclaim in argument) → Formative Check (students assess
their own opening argument: what evidence would you add or revise?).

**Non-negotiables for 9–12:** analysis of *how* and *why*, not just *what* — effect on a
specific audience in a specific rhetorical context; full texts at full difficulty (no
excerpting around hard passages, no summaries in place of originals, no pre-explaining);
counterclaim by grade 11, and rhetorical analysis attends to audience, purpose, and context.

---

### Section structure — all grade bands

1. **At a glance** — standard verbatim in a `special` callout (the ONE verbatim quote — everywhere else standards go by code + a short gist); a one-line lesson arc naming the phases with minutes so the period's shape is visible before any detail; anchor text (title + genre + Lexile if known, or [suggested] flag); materials list — name each item plainly (e.g. "Picture cards, 18")
2. **Learning goal** — Big Idea (enduring understanding, 1 sentence tied to the text and unit); SWBAT bullets drawn from KG learning components (learning-commons-kg.md, ELA call 2), naming specific sub-skills; Prerequisite (prior standard by code + gist + 1 sentence on prior knowledge assumed)
3. **Vocabulary & anticipated challenges** — 2–3 Tier 2 target words with definitions and text context; 3 misconceptions specific to this text and task, drawn from the KG or training knowledge, each formatted: *What students do* / *Why it happens* / *Teacher move*
4. **Lesson sequence** — phases per grade band above; in every phase where students work (reading, word work, writing, sorting): 3+ look-fors each naming the specific student behavior, why it matters for the standard, and what to do; in every discussion phase: specific text-dependent prompts (not generic)
5. **If you adapt this lesson** — last section, after the exit ticket: the 2–3 parts the lesson
   depends on, each named as the part itself (a noun phrase) with a brief reason grounded in the
   research (Science of Reading for K–2 phonics; text complexity for 3–12), including the lesson's
   central representation or routine and its one-sentence why.

→ **Section structure complete. Proceed to the draft (when the teacher chose one) or Step 5.**

## Exit ticket guidance

The exit ticket is the last phase in Lesson Sequence (`from_shared:exit_ticket` under its phase header). One item targeting the hardest inference or application the standard requires. K-2 phonics: word-reading + word-spelling. K-2 comprehension: oral or simple written check. 3-12: text-dependent question requiring evidence; 6-12 may instead use a return-to-the-Launch-quick-write self-assessment. Three sort buckets (Got it / Almost there / Needs re-teaching).

---

## Writing lesson.json — ELA mapping

*Every path writes this into `lesson.json` (5a); otherwise it decides content and which page carries
it, never layout.*

When you reach Step 5 (Output) in SKILL.md, register ELA content in `shared` and compose
`documents[]` like this:

- `shared.subject`: `"ELA"`.
- `shared.standard_code` / `shared.standard_text`: the CCSS-ELA standard, verbatim
- The anchor text or shared writing prompt as `shared.anchor_task`:
  `{teacher: <how to introduce/read it aloud>, student: <the task as the student reads it,
  or null when the launch is purely oral>}`.
- The anchor text itself (if reproduced) as its own key — e.g. `shared.passage`:
  `{type: "source_card", title, author, excerpt}`. If the text is teacher-supplied or
  copyrighted, don't reproduce it — the lesson plan names it (title, author, where it lives)
  in Materials and the phase that uses it.
- Each text-dependent question / writing task as `shared.q1`..`qN`:
  `{student: <prompt>, teacher?: <what a strong answer cites>}`.
- `shared.exit_ticket`: `{student: <prompt>, teacher?: <collection note>}`. The sort
  criteria are a `cards` block you place in the lesson plan after pulling the exit
  ticket (see `example_lesson.json`).
- `shared.vocabulary`, `shared.misconceptions`, `shared.look_fors` as in the
  `references/lesson-json.md` schema.

**Which documents to emit.** A K-2 phonemic-awareness or oral-language lesson (RF.*.2,
RF.*.3 phonics warm-ups, listening-comprehension) often has **no `student_materials`
document** — students hold response cards or nothing. Say so in the lesson plan's Materials
line and in your message to the teacher. For 3–12 reading/writing lessons, emit
`student_materials`; if the anchor text is reproduced, also emit a `source_packet` document
containing just `from_shared:passage`.

**Student page layout** (when emitted) — start from this and adapt:

```
sections:
  "Before you read"        from_shared:anchor_task ; answer_box if a written prediction
  "Text"                   from_shared:passage   (omit when the text isn't reproduced)
  "Read and respond"       for each question k:
                             group[ {type: from_shared, key: qk, label: "k"},
                                    answer_box ]
                           page_break
  "<exit heading, kid-facing>"     group[ from_shared:exit_ticket, answer_box ]
```

**Observation template layout** matches the math layout in `references/math.md`.

---

Copyright 2026 Anthropic, PBC · Copyright 2026 Learning Commons · SPDX-License-Identifier: Apache-2.0
