# Learning Commons Knowledge Graph — call sequences

Used by `k12-lesson-plan-creation` Step 2 **only when the LC Knowledge Graph tools are available**.
If they are not, skip this file entirely (SKILL.md Step 2 has the fallback).
Each section below is the call sequence for one subject. Calling the KG when connected is
mandatory; not calling it is a critical failure.

## Resolving the standard (all subjects)

Resolve the standard with `find_standard_statement`, passing `academicSubject` and `jurisdiction` (the U.S. state) when they're known:

- **A code is provided** (named in the source lesson or by the teacher): search by code — `find_standard_statement(code=<code>, academicSubject="<subject>")`. A code search matches both the code itself and everything beneath it (prefix match): a leaf like `3.NF.A.1` returns just that standard, while a parent like `2.OA` returns `2.OA` plus all `2.OA.*`. **If it returns nothing**, the code's format probably doesn't match the graph's — fall back to keyword search (below); its results come back with real `code` values that reveal the correct format, which you can use to retry the code search.
- **No code provided**: start with keyword search — `find_standard_statement(keywords=["<word or phrase>", "<word or phrase>", …], academicSubject="<subject>")`. `keywords` is a **list** of topic words/phrases; a standard matches if ANY of them appears in its description. Pick the best-matching standard from the returned `standards` array — its `code` can seed a follow-up code search for related standards (e.g. its parent prefix to pull the whole family).

When a returned standard has children, they come back in its `subStandards` array — use whichever is most relevant to the user's request, the standard itself or one of its sub-standards.

**Cap at 3 search attempts total.** Results from the wrong grade band or course count as
a miss — a high-school US History request answered with elementary codes means the search
terms missed, so spend the remaining attempts with different keywords (the course name,
the era, the standard family) rather than falling back early. If no usable standard after
3 calls to `find_standard_statement`, stop searching — proceed with the best-matching
standard from training knowledge for the grade and topic, and add the partial-coverage
footer to the lesson plan. Never call `find_curriculum_lessons` to locate a standard.

From the chosen standard, extract: the verbatim statement text, its `code`, and `caseIdentifierUUID` (store — required for all subsequent calls). When the statement has lettered sub-parts, the verbatim quote is the sub-part(s) this lesson targets, with the parent named by code.

## Mathematics

Call BEFORE drafting. Not calling when connected is a critical failure. Make all calls, extract only what is specified below, then proceed directly to Step 3 — KG findings surface in chat only through the draft's one-line standard read-back, never as a results summary.

The only cross-call data dependencies are the standard's `caseIdentifierUUID` (used by steps 2–5) and the `lessonIdentifier` that `find_curriculum_lessons` returns (used by `find_materials_for_lesson`). So: resolve the standard, then issue the step 2–4 calls and `find_curriculum_lessons` — each with its full parameters as specified below — as one parallel batch, then fetch materials.

**Available tools:** `find_standard_statement`, `find_standards_progression_from_standard`, `find_misconceptions_for_standard`, `find_learning_components_from_standard`, `list_standards_for_mathematical_practice`, `find_curriculum_lessons`, `find_materials_for_lesson`.

1. **Standard**: Resolve the standard per *Resolving the standard* above with `academicSubject="Mathematics"`. Use the verbatim statement text exactly as written in the lesson plan's standard callout.

2. **Prerequisite**: Call `find_standards_progression_from_standard(caseIdentifierUUID, direction="backward")` → extract: the single primary prerequisite standard, verbatim. Use in the LEARNING GOAL section. Non-negotiable — not naming the prior standard is a critical failure.

3. **Learning components**: Call `find_learning_components_from_standard(caseIdentifierUUID)` → extract: up to 5 sub-skill descriptions (unknown positions, problem types). Use directly as SWBAT bullets and as look-for row labels in the observation template. Discard the rest.

4. **Misconceptions**: Call `find_misconceptions_for_standard(caseIdentifierUUID, subject="Mathematics")` → extract: the 3 most relevant misconceptions. For each keep only the student behavior and the teacher move, rewritten in your own words. If no results, draft 3 from training knowledge.

5. **Lesson materials**: Call `find_curriculum_lessons(caseIdentifierUUID=<uuid from step 1>, author="Illustrative Mathematics")` → select the single most relevant lesson (grade-level match first). Call `find_materials_for_lesson(lessonIdentifier, materialSource=["lesson", "activity"])` for the lesson overview and activity materials in one call → extract: (a) activity names and sequence, (b) problem types and unknown positions addressed, (c) any explicit discourse moves. Discard full activity narratives and student-facing text — these must not be reproduced verbatim.

6. **SMPs**: Choose 2–3 from training knowledge. No KG call needed.

**Curriculum-terminology check (if not IM-confirmed):** Before proceeding, scan your working notes and verify they contain zero mentions of "Illustrative Mathematics," "IM," any MLR name (MLR 1–8), "Compare and Connect," "Stronger and Clearer Each Time," or any IM lesson/activity title. Remove any that remain — a teacher who has not confirmed IM must not receive IM-specific terminology in the lesson or in chat (the same rule as SKILL.md's Copyright guardrail).

**If KG not connected:** draft from best knowledge; add footer: *"Generated without the Learning Commons Knowledge Graph. Standards and misconceptions reflect general best practice."*

→ **KG phase complete. Proceed immediately to Step 3.**

---

## ELA

Call BEFORE drafting. Not calling when connected is a critical failure. Make all calls in sequence, extract only what is specified, then proceed directly to Step 3 — KG findings surface in chat only through the draft's one-line standard read-back, never as a results summary.

**Available tools:** `find_standard_statement`, `find_learning_components_from_standard`

1. **Standard**: Resolve the standard per *Resolving the standard* above with `academicSubject="English Language Arts"` (codes look like RL.4.3, RI.6.6, RF.1.2b, W.8.1, L.5.4). Use the verbatim statement text exactly as written in Section 1.

2. **Learning components**: Call `find_learning_components_from_standard(caseIdentifierUUID)` → extract: up to 5 sub-skill descriptions if available. Use directly as SWBAT bullets in Section 2. Discard the rest.

3. **Text complexity check**: If an anchor text is identified (from teacher or KG), note whether its Lexile falls in the correct CCSS grade-band range. Flag if outside band.

**If KG not connected:** draft from best knowledge; add footer: *"Generated without the Learning Commons Knowledge Graph. Standards and misconceptions reflect general best practice."*

→ **KG phase complete. Proceed immediately to Step 3.**

---

## Science

Call BEFORE drafting. Not calling when connected is a critical failure. Make all calls in sequence, extract only what is specified, then proceed directly to Step 3 — KG findings surface in chat only through the draft's one-line standard read-back, never as a results summary.

**Available tools:** `find_standard_statement`, `find_curriculum_lessons`, `find_materials_for_lesson`.

Note: `find_learning_components_from_standard` and `find_standards_progression_from_standard` do **not** return data for science standards — do not call them.

1. **Standard**: Resolve the standard per *Resolving the standard* above with `academicSubject="Science"` (the code is an NGSS Performance Expectation, e.g. `MS-LS2-3`, `3-LS1-1`, `HS-PS1-1`). Use the verbatim statement text exactly as written in Section 1.

2. **OpenSciEd unit and lesson**: Call `find_curriculum_lessons(caseIdentifierUUID=<uuid from step 1>, author="OpenSciEd")` → select the single most relevant lesson (grade-level match first, then closest topic match). Call `find_materials_for_lesson(lessonIdentifier, materialSource=["activity"])` → extract: (a) unit anchoring phenomenon; (b) unit driving question; (c) this lesson's investigative phenomenon or question; (d) this lesson's position in the unit storyline; (e) which SEP(s) and CCC(s) are foregrounded; (f) any specific routines or activity structures used. **Do NOT reproduce OSE student-facing text, investigation prompts, or discussion questions verbatim — these must be rewritten as original content.**

**If KG not connected:** draft from best knowledge; add footer: *"Generated without the Learning Commons Knowledge Graph. Standards and OpenSciEd alignment reflect general best practice."*

→ **KG phase complete. Proceed immediately to Step 3.**

---

## Social Studies


Use the KG to find the authoritative standard statement for this topic and grade band. This grounds the lesson in the actual standard rather than a paraphrase.

1. **Standard**: Resolve the standard per *Resolving the standard* above with `academicSubject="Social Studies"` and `jurisdiction="<state>"` (required — Social Studies standards live only under the state, never `Multi-State`). Use the verbatim statement text in the lesson plan header under `**Standard:**`, and let it anchor the compelling question and formative task.

**If no standard is found:** align the lesson to the most relevant state specific standard from training knowledge, and note briefly: *"Standard lookup not available for [state/code]."* Do not halt generation.

→ **KG phase complete. Proceed immediately to Step 3.**

---

Copyright 2026 Anthropic, PBC · Copyright 2026 Learning Commons · SPDX-License-Identifier: Apache-2.0
