# Math — lesson pedagogy

Loaded by `k12-lesson-plan-creation` when the subject is **math**.

## Clarify
Before asking anything, assess the following from all available conversation signals:

**1. State detection** Scan the conversation for any state signal — teacher mentions a state name, uses state-specific codes (TEKS, SOL, OAS, CA-CCSS, etc.), or says "I teach in [state]." If found, store as state = [state name] and pass it as jurisdiction in the KG standard lookup. Update the default standard framework to match.

**2. Curriculum detection.** Before asking anything, determine whether the teacher is likely using IM (Illustrative Mathematics) curriculum. Look for signals anywhere in the conversation — not just the current prompt: explicit name ("IM", "Illustrative Mathematics", "IM 360"), IM-specific terminology (MLRs, cool-down, "Stronger and Clearer Each Time", IM unit or lesson references), or context that makes IM use probable. If signals are present, treat as **IM-confirmed** and proceed. If absent, treat as **not IM-confirmed**.

When key information is missing, ask. Priority: (1) grade level if missing, (2) topic if missing, (3) curriculum if not inferable, (4) state if not inferable. Infer everything else. Defaults applied silently: 45–60 min, universal access design, CCSS (overridden by the detected state's framework when State Detection finds one).

---

## Standards grounding

Follow **Step 2 — Ground in standards** in SKILL.md: if the Learning Commons Knowledge Graph
is connected, use the Mathematics section of `references/learning-commons-kg.md`; if not,
proceed from best knowledge and add the disclaimer footer.

## Build the lesson

**For all lessons**
Include at least one visual scaffold registered in `shared` (a `data_table`, `number_line`,
or `fill_table` organizer) and pulled into the lesson plan with the
teacher-facing rationale beside it. Whether it also appears on the student page depends on
what it is: a blank `fill_table` students complete or a `number_line` they mark belongs on
the worksheet; a worked reference table that shows the operation or answer structure is
teacher-only — printing it gives away the thinking.

Be sure that overall timing and timing for each section is realistic - do not overload the lesson.

### Curriculum branching — apply before drafting

**If IM-confirmed:**
Use **Launch → Explore → Discuss → Synthesize → Exit Ticket** exactly. Apply IM-specific features:
- Discourse: *Compare and Connect*, *Stronger and Clearer Each Time*, *Think-Pair-Share*
- MLRs: use KG recommendations; otherwise default to MLR 2 (Collect and Display) in Explore, MLR 7 (Compare and Connect) in Discuss, MLR 8 (Discussion Supports) where discussion needs support
- Name 2–3 SMPs verbatim in Section 1; keep tone teacher-friendly, not academic

**If not IM-confirmed:**
Use **Launch → Explore → Discuss → Synthesize → Exit Ticket** (problem-based). Do NOT use IM-specific terminology: no MLR names, no *Compare and Connect*, no *Stronger and Clearer Each Time*. Use Think-Pair-Share and Turn-and-Talk.
- **K–2**: CGI — Explore must include at least one start-unknown and one change-unknown problem; for add/subtract story-problem standards the set spans all four situation types (add-to, take-from, put-together/take-apart, compare); exit ticket must target start-unknown or change-unknown; no strategy modeling before student attempt; the visual model students use (tape diagram, number bond, drawing) appears in the materials themselves — on the worksheet or anchor chart — not as an offer
- **3–5**: Problem-based, gradual release; array/area models in Discuss
- **6–8**: Problem-based; ratio tables, double number lines, coordinate graphs
- **9–12**: Mathematical modeling; formalize notation in Synthesize, not Launch

### Problem set — structural variety is required, not optional

Before writing the practice problems (`shared.p1`..`pN`), ENUMERATE the standard's structural cases — the full span
from the baseline case (the one every student must clear) to the structurally hardest case
(the one students most often get wrong: start-unknown for K–2 story problems; a product
smaller than both factors for decimal multiplication; the missing-leg case for the
Pythagorean theorem; a midpoint or just-below-boundary number for rounding; a
linear-but-not-proportional relationship for proportionality; and so on for other
standards). Then write the set so EVERY enumerated case is a numbered, required problem (or
the exit ticket), with its case named in that problem's `teacher` facet.

Coverage rules:
- A structural case that appears only in prose — the SWBAT, an anticipated challenge, a
  teacher move, or the Discuss notes — does NOT count as covered. If the plan's prose names
  a case, a numbered problem must present it to students.
- Emphasizing the hardest case never licenses dropping the baseline case: a set of all-hard
  problems fails coverage exactly as a set of all-easy ones does.
- The standard's number domain is part of the variety: if the standard or SWBAT says
  rational numbers, at least one required problem uses fractions or decimals —
  whole-number-only sets do not cover it.
- Never relegate a required structural case to an optional extension or bonus — if it only
  appears as a challenge add-on, most students never meet it.
- State once which problem carries each case (exit ticket included) — a coverage gap
  should be visible at a glance, to you and to the teacher.

### Section structure — both paths

1. **At a glance** — standard verbatim in a `special` callout (the ONE verbatim quote — everywhere else standards go by code + a short gist); a one-line lesson arc naming the phases with minutes ("Launch 8 → Explore 15 → Discuss 12 → Synthesize 5 → Exit 5") so the period's shape is visible before any detail; materials — name each item plainly (e.g. "Number cards 0-20"); SMPs named
2. **Learning goal** — Big Idea (enduring understanding, 1 sentence); SWBAT; Prerequisite (prior standard by code + one plain sentence on what students can already do and how today builds on it)
3. **Vocabulary & anticipated challenges** — 3–5 key terms with brief definitions; 2–3 misconceptions each as: *What students do* / *Why it happens* / *Teacher move*
4. **Lesson sequence** — phases per curriculum branch above; **Discuss gets at least 10 minutes** (in a short warm-up-style request, shrink the other phases, not Discuss); in Explore: 3+ look-fors each naming the student response, why it matters, and what to do with it — and if the anchor task admits more than one correct response or equation, one look-for must say so explicitly so the teacher accepts all of them; in Discuss: at least one named student-to-student talk move (Think-Pair-Share, Turn-and-Talk, partner compare, agree/disagree) + specific discourse prompts (not generic)
5. **If you adapt this lesson** — last section, after the exit ticket: the 2–3 parts the lesson
   depends on, each named as the part itself (a noun phrase) with brief reasoning, including the
   lesson's central representation (the visual or model students work with) and its one-sentence
   why. Rationale lives here, after the teaching path — a teacher prepping reads the arc first, the
   reasoning second.

## Exit ticket guidance

The exit ticket is the last phase in Lesson Sequence (`from_shared:exit_ticket` under its phase header).

- It IS the **structurally hardest enumerated case** (from the problem-set enumeration above; K–2: start-unknown or change-unknown), never a mid-difficulty stand-in. Pick it with the **misconception test**: a student who holds the lesson's primary anticipated misconception must get the exit ticket WRONG. If that student would get it right, you picked an affirming instance — swap it for the discriminating one (a lesson distinguishing X from not-X exits on the not-X case; a lesson fixing a placement habit exits where that habit produces a wrong answer). Name the case in `shared.exit_ticket.teacher`.

- **Verify the exit ticket and every answer key by working the problem**: the stated answer is the one the problem actually produces, and the operation count matches the standard (a one-step-equation lesson exits on a one-step equation).

- 3 sort buckets — *Got it* / *Almost there* / *Needs re-teaching* — **each with explicit criteria** describing what a response in that bucket contains (e.g. "Got it: correct equation with the unknown where it lives in the story", not the bare label); all three criteria appear in the lesson plan, never truncated to labels.

---

## Writing lesson.json — math mapping

*Every path writes this into `lesson.json` (5a); otherwise it decides content and which page carries
it, never layout.*

When you reach Step 5 (Output) in SKILL.md, register math content in `shared` and compose
`documents[]` like this:

- `shared.subject`: `"Mathematics"`; `shared.smps`: the 2–3 SMPs, named verbatim.
- `shared.standard_code` / `shared.standard_text`: the CCSS-M standard, verbatim
- `shared.anchor_task`: `{teacher: <launch script + facilitation note>, student: <the task as
  the student reads it, second person>}`.
- Each practice problem as its own key — `shared.p1`..`pN`: `{student: <prompt text>}`,
  optionally `{teacher: <what to watch for on this item>}` and `stimulus: [blocks]` (a
  `data_table` the problems share, a `number_line`, etc.). A shared data set used by several
  problems can be its own key (e.g. `shared.prices_table`) and pulled once before the set.
- Register the visual scaffold as its own `shared` key (e.g. `shared.hundreds_chart`,
  `shared.prices_table`, `shared.tape_diagram`) — a `data_table`, `number_line`, or
  `fill_table` block — and pull it into the lesson plan next to the rationale. Pull it onto
  the student page only when it is something students work with (a blank organizer, a number
  line to mark, the data set the problems analyze); a worked reference table the teacher
  uses to structure the mini-lesson stays teacher-side.
- `shared.exit_ticket`: `{student: <prompt — a fresh item, never a duplicate of a practice
  problem>, teacher: <collection note>}`. The sort criteria are a `cards` block you place in
  the lesson plan after pulling the exit ticket (see `example_lesson.json`).
- `shared.vocabulary`, `shared.misconceptions`, `shared.look_fors`: register each as the
  block you want rendered (a `table` for misconceptions, a `list` for look-fors) — there is
  no special-case rendering by key name.

**Student page layout** (the `id: "student_materials"` document) — start from this skeleton
and adapt:

```
sections:
  "<warm-up heading, kid-facing>"  group[ from_shared:anchor_task, answer_box ]
  "<practice heading>"     optional callout(student-note) — a brief reminder, only when one helps
                           from_shared:<visual-scaffold key>   ← only when it is something
                             students work with (blank fill_table, number_line, the data
                             set the problems analyze) — a worked reference table is
                             teacher-only
                           for each problem k:
                             group[ {type: from_shared, key: pk, label: "k"},
                                    answer_box (bare -- it sizes to the grade band;
                                    ruled: true when the answer is composed sentences) ]
                           on the ONE problem whose hard part is the writing move, its
                             group also carries the sentence support -- plain text before
                             the answer_box (see Sentence supports in `references/output.md`)
                           page_break
  "<exit heading, kid-facing>"     group[ from_shared:exit_ticket, answer_box ]
```

**Observation template layout** (the `id: "observation_template"` document):

```
sections:
  "How to use this"        one-paragraph instructions
  "Look-fors"              from_shared:look_fors
                           fill_table headers=[Student, Strategy seen, Next step] blank_rows=8
  "Anticipated challenges" from_shared:misconceptions
  "Exit-ticket sort"       from_shared:exit_ticket
```

Worked example: `references/example_lesson.json`.

---

Copyright 2026 Anthropic, PBC · Copyright 2026 Learning Commons · SPDX-License-Identifier: Apache-2.0
