# Science — lesson pedagogy

Loaded by `k12-lesson-plan-creation` when the subject is **science**.

## Clarify

Before asking anything, assess the following from all available conversation signals:

**1. State detection:** Scan the conversation for any state signal — teacher mentions a state name, uses state-specific codes (TEKS, SOL, OAS, CA-NGSS, etc.), or says "I teach in [state]." If found, store as state = [state name] and pass it as jurisdiction in the KG standard lookup. Update the default standard framework to match.

**2. Curriculum detection.** Look for signals that the teacher is using OpenSciEd anywhere in the conversation — not just the current prompt: explicit name ("OpenSciEd", "OSE"), OSE-specific terminology (anchoring phenomenon, driving question, consensus model, "figuring out"), or context that makes OSE use probable. If signals are present, treat as **OSE-confirmed** and proceed. If absent, treat as **not OSE-confirmed**.

**3. Grade band.** Determine from grade level which band applies:
- **K–2**: concrete phenomena, teacher-facilitated sensemaking, oral and drawn models
- **3–5**: transitional — written Claim-Evidence-Reasoning (CER) begins, mechanistic models, simple data analysis
- **6–8**: integrated across disciplines, quantitative reasoning, formal argumentation
- **9–12**: mathematical modeling, extended investigations, societal/ethical dimensions

**4. Standard and phenomenon context.** Note whether the teacher has specified a state or NGSS Performance Expectation code (e.g., `MS-LS2-3`) or a topic. Note whether they've specified an anchoring phenomenon or unit context. If not, draw from the KG calls (see learning-commons-kg.md). Flag any selections in Section 1 as suggested.

When key information is missing, ask. Priority: (1) grade level if missing, (2) topic or standard if missing, (3) unit position if helpful context (4) state if not inferable. Infer everything else. Defaults applied silently: NGSS, 45–60 min, universal access design.

---

## Standards grounding

Follow **Step 2 — Ground in standards** in SKILL.md: if the Learning Commons Knowledge Graph
is connected, use the Science section of `references/learning-commons-kg.md`; if not,
proceed from best knowledge and add the disclaimer footer.

## Build the lesson

**For all lessons** 
include at least one visual scaffold with a teacher-facing rationale justifying the choice. 

Also be sure that overall timing and timing for each section is realistic - do not overload the lesson.

### Curriculum branching — apply before drafting

**If OSE-confirmed (OpenSciEd):**
The teacher already has the OpenSciEd curriculum. Write a **distinct lesson** that complements rather than duplicates what they already have — do not replicate or lightly adapt any OSE lesson. Use the KG OSE materials (learning-commons-kg.md, Science call 2) to understand what phenomenon, practices, and routines OSE uses for this standard, then design an original investigation and discussion sequence that covers the same three-dimensional learning differently.

Use OSE format and language throughout, on top of the grade-band structure below:
- Learning targets stated as "Students will figure out…" or "Students will use [SEP] to [DCI/CCC]"
- Driving question posted and returned to at lesson close
- Consensus model revision as the primary explanation-building move
- Class tracking board or "what we know / what we're still figuring out" updated each lesson
- CER (Claim–Evidence–Reasoning) as the formative writing structure

**If not OSE-confirmed:**
Use the KG OSE materials (learning-commons-kg.md, Science call 2) as an HQIM design exemplar — draw on phenomenon selection, practice foci, and task logic to calibrate quality, then write original content. Do NOT use OSE-specific terminology: no "consensus model", no driving question framing, no OSE unit or lesson references in the plan.

---

### Grade band — apply before drafting

Grade band is the primary structural branch. Determine from grade level and apply the matching structure.

---

#### K–2: Concrete Phenomena, Teacher-Facilitated Sensemaking

Phases: Launch Phenomenon → Investigation → Sensemaking Discussion → Model/Representation → Exit Ticket

- **Launch Phenomenon — 5–10 min**: Show or do the phenomenon directly — something students can observe, touch, or watch. Do NOT explain it. Ask: "What do you notice? What do you wonder?" Record student observations and questions. Post the lesson's driving question in simple language.
- **Investigation — 15–20 min**: Hands-on exploration. Students observe, sort, measure, or build. Activity generates concrete data or observations relevant to the phenomenon. Instructions are brief, visual, and modeled. Students record through drawing + simple labels — not fill-in-the-blank worksheets.
- **Sensemaking Discussion — 10 min**: Teacher facilitates whole-class discussion using students' observations as raw material. Ask students to share what they noticed and connect it to the driving question. Teacher does NOT reveal the explanation — students construct it. Record emerging ideas on board.
- **Model/Representation — 5–10 min**: Students draw a model to explain what they think is happening. For OSE-confirmed: students update a class consensus model displayed on the wall. Focus on: what you can see AND what you can't see but infer.
- **Exit Ticket — 3–5 min**: One drawing or oral prompt: "Draw what you think is happening and tell me why."

**Non-negotiables for K–2:**
- Phenomena must be directly observable — no abstract explanations, no videos of distant phenomena as the primary hook.
- Investigation before explanation — students collect data first; teacher does not explain the phenomenon before they investigate.
- Models are the primary representation — drawings that show mechanism, not just illustration.

---

#### Grades 3–5: Written Claim-Evidence-Reasoning Begins, Mechanistic Models

Phases: Launch Phenomenon → Investigation → Sensemaking Discussion → Claim-Evidence-Reasoning Writing → Model Update → Exit Ticket

- **Launch Phenomenon — 5–10 min**: Present a specific, puzzling observable event. Do NOT reveal the explanation. Ask: "What do you notice? What do you wonder? What questions do we need to answer to explain this?" Post the driving question. Connect explicitly to prior lessons: "Last time we figured out ___. Does that help us here?"
- **Investigation — 15–20 min**: Students carry out an investigation (lab, data analysis, or scientific text analysis) to gather evidence. Assign a clear SEP role: are they planning an investigation, analyzing data, or constructing an explanation from a text? Students record data in a structured format. Look-fors: 3+ named, with specific student behaviors and teacher moves.
- **Sensemaking Discussion — 10–15 min**: Think-Write-Pair-Share → whole class. Teacher sequences student responses from simple observations toward mechanistic explanations. Push explicitly toward the CCC: "What pattern do you notice in your data? What does that tell us about cause and effect here?"
- **Claim-Evidence-Reasoning Writing — 10 min**: Students write a structured response. Claim–Evidence–Reasoning format required.
- **Model Update — 5 min**: Students add to or revise their model to incorporate today's new understanding. What changed? What does the model now show that it didn't before?
- **Exit Ticket — 3–5 min**: A new small phenomenon (not the one investigated). Students apply today's CCC/DCI: "Use what you figured out today to explain why ___." Sort: *Got it* / *Almost there* / *Needs re-teaching*.

**Non-negotiables for 3–5:**
- CER every lesson that involves investigation. If a student's response doesn't include evidence from the investigation and reasoning that connects it to a science idea, it is not complete.
- Models must be mechanistic — show how and why, not just label what. A labeled diagram that could have been drawn before the lesson is not a model revision.
- Crosscutting concepts must be named explicitly by students, not just implied. Teachers should post the relevant CCC and require students to use it in discussion and writing.

---

#### Grades 6–8: Integrated, Quantitative, Formal Argumentation

Phases: Launch Phenomenon → Investigation → Argumentation Discussion → Claim-Evidence-Reasoning Explanation → Model Revision → Formative Check

- **Launch Phenomenon — 5–10 min**: Present a specific, complex observable event. Students write a brief initial explanation before investigating (they will return to this). Post the unit driving question. Connect to the unit storyline: "We've been trying to explain ___. Last lesson we figured out ___. Here's something new that our model needs to be able to explain."
- **Investigation — 20–25 min**: Students carry out a quantitative investigation or data analysis. Assign the SEP explicitly. Mathematical reasoning is central — graphs, rates, proportions, computational models as appropriate. Students should be analyzing, interpreting, and making sense of data — not just recording it. Look-fors: 3+ named, with specific behaviors and teacher moves for both the SEP in use and the foregrounded CCC.
- **Argumentation Discussion — 15 min**: Students defend claims with data. Teacher facilitates evidence-based argumentation — not just sharing answers. Require students to cite specific data points, not just patterns. Push toward the CCC explicitly: "What does your data tell us about [energy and matter / systems / cause and effect]?" For OSE-confirmed: update class consensus model or tracking board as part of discussion.
- **Claim-Evidence-Reasoning Explanation — 10 min**: Written evidence-based explanation. Grades 6–7: Claim-Evidence-Reasoning format. Grade 8: introduce competing explanations — students must address and rebut an alternative explanation.
- **Model Revision — 5–10 min**: Revise the explanatory model (individual and/or class consensus) to reflect new understanding. What does the model now explain that it couldn't before? What does it still not explain?
- **Formative Check — 5 min**: Students compare their opening quick-write to their revised explanation: "What changed in your thinking? What specific evidence caused that change?"

**Non-negotiables for 6–8:**
- Quantitative reasoning is not optional. If the data is quantitative, students must use numbers — not just qualitative descriptions — in their claims and CERs.
- Argumentation requires evidence from the investigation, not from prior knowledge. "I already knew that" is not scientific evidence.
- Model revision is cumulative. By the end of the unit, the class consensus model should visibly show the progression of understanding across lessons.

---

#### Grades 9–12: Mathematical Modeling, Societal Dimensions, Sustained Investigation

Phases: Launch Phenomenon → Investigation → Scientific Argumentation → Explanation/Modeling → Science-Society Connection → Formative Check

- **Launch Phenomenon — 5–10 min**: A complex, socially or scientifically relevant observable phenomenon. Students write an initial mechanistic explanation independently — silence is productive. Post the unit driving question. Connect to the unit's developing explanatory model: what piece of the big puzzle does this lesson investigate?
- **Investigation — 20–25 min**: Extended, student-directed investigation. Students may be designing their own procedures, analyzing real-world data sets, using computational simulations, or evaluating competing models. Mathematical modeling is central where relevant — equations, graphs, computational tools as explanatory tools. Look-fors: 3+ named for both the primary SEP and the CCC.
- **Scientific Argumentation — 15 min**: Student-to-student discourse. Teacher probes; does not direct. Students cite specific data and quantitative evidence. Surface competing explanations or models and evaluate them. Require: "What evidence would make you change your mind?" Always debrief argumentation quality, not just content: "Did we distinguish between a claim and evidence? Whose idea changed because of someone else's evidence?"
- **Explanation/Modeling — 15 min**: Sustained written explanation or formal model construction. Uses SEPs at full sophistication: develop a mathematical model, construct a scientific explanation citing quantitative evidence, design a solution with engineering justification. Counterclaim or alternative-model acknowledgment required.
- **Science-Society Connection — 5 min**: Explicit discussion of implications: how does this scientific understanding connect to a real-world decision, policy, or ethical question? This is not optional enrichment — it is part of the NGSS vision for high school science.
- **Formative Check**: Students return to opening quick-write. Self-assess: "What in your original explanation was correct? What was incomplete or wrong? What specific evidence revised your thinking?"

**Non-negotiables for 9–12:**
- Mathematical models are explanatory, not decorative. An equation or graph that a student cannot connect to a physical mechanism is not modeling — it is calculation. Students must explain what each variable represents and why the relationship takes the form it does.
- Scientific uncertainty is explicit. High-quality HS science acknowledges where models break down, where data is limited, and what remains genuinely unknown. Treating scientific knowledge as settled facts undercuts the epistemic goal of the standards.
- Science–society connections are substantive, not tacked on. Require students to reason from the science to the social/ethical implication — not just name a "real-world connection."

---

### Section structure — all grade bands

1. **At a glance** — standard verbatim in a `special` callout; a one-line lesson arc naming the phases with minutes so the period's shape is visible before any detail; anchoring phenomenon (title / brief description, or [suggested] flag); materials list — name each item plainly (e.g. "Data-recording cards")
2. **Three-dimensional learning targets** — state each dimension explicitly and separately, with framework names spelled out: Science and Engineering Practice ("Students will [practice verb] to [purpose]"); Disciplinary Core Idea ("Students will understand that [specific content idea]"); Crosscutting Concept ("Students will apply [named concept] to [specific use]"). Do not merge dimensions into a single vague objective.
3. **Unit storyline context** — 2–3 sentences. When the teacher has said where this lesson sits in a unit, place it: what students figured out last time, how today advances the explanation. When they haven't, write the lesson to stand alone and connect it by concept, not by position — name the ideas it builds on and the ones it pairs with ("builds on what students know about living things; pairs naturally with cells whenever you teach them"). Schools sequence topics their own way; a placement guess from the standards' canonical order is only right for schools that follow it.
4. **Vocabulary** — a reference list of the terms this lesson introduces, with
   student-friendly definitions. A term is here because a phase teaches it (anchored to
   something concrete — the diagram, an analogy, what students just observed); a term on a
   student page that no phase teaches is a gap in the lesson, not in this list.
5. **Anticipated student ideas & misconceptions** — up to 3 entries from the KG OSE-materials call or training knowledge, each formatted: *What students think* / *Why it persists* / *Teacher move*
6. **Lesson sequence** — phases per grade band above; in every investigation phase: 3+ look-fors each naming the specific student behavior, why it matters for the 3D standard, and what to do; in every discussion phase: specific science-based prompts (not generic)
7. **If you adapt this lesson** — last section, after the exit ticket: the 2–3 parts the lesson
   depends on, each named as the part itself (a noun phrase) with a brief reason grounded in
   three-dimensional learning, including the lesson's central representation (model, diagram, or
   data display) and its one-sentence why.

→ **Section structure complete. Proceed to the draft (when the teacher chose one) or Step 5.**

## Exit ticket guidance

The exit ticket is the last phase in Lesson Sequence (`from_shared:exit_ticket` under its phase header). One item that requires students to apply today's DCI using a SEP and the lesson's CCC. K-2: a drawing or oral prompt. 3-5: a new small phenomenon (not the one investigated) that students explain using what they figured out today. 6-12: return to the opening quick-write and self-assess what evidence changed your thinking. Three sort buckets (Got it / Almost there / Needs re-teaching).

---


## Writing lesson.json — science mapping

*Every path writes this into `lesson.json` (5a); otherwise it decides content and which page carries
it, never layout.*

When you reach Step 5 (Output) in SKILL.md, map science content to the material-source JSON like this:

- `shared.subject`: `"Science"`
- `shared.standard_code` / `shared.standard_text`: the Performance Expectation, verbatim
- `shared.anchor_task`: the anchoring phenomenon —
  `{teacher: <how to present it without explaining it>, student: <what students observe/do>}`.
- Each investigation or explanation task as `shared.t1`..`tN`:
  `{teacher: <facilitation script>, student: <the task as students read it>, stimulus?: [data
  table or diagram blocks both pages show]}`.
- `shared.exit_ticket`: `{student: <prompt>, teacher?: <collection note>}`. The sort
  criteria are a `cards` block you place in the lesson plan after pulling the exit
  ticket (see `example_lesson.json`).
- Three-dimensional learning targets: three separated bullets, one per dimension, each
  labeled with the spelled-out name (Science and Engineering Practice / Disciplinary Core
  Idea / Crosscutting Concept).
- In the observation template, prefix each look-for with its dimension so the teacher sees
  which one they're watching for.
- `shared.vocabulary`, `shared.misconceptions`, `shared.look_fors` as in the
  `references/lesson-json.md` schema.
- Student-page section headings in plain inquiry language ("What do you notice?",
  "Investigation") — you compose them directly in the document's sections.

---

Copyright 2026 Anthropic, PBC · Copyright 2026 Learning Commons · SPDX-License-Identifier: Apache-2.0
