# Social Studies — lesson pedagogy

Loaded by `k12-lesson-plan-creation` when the subject is **social studies / history**. This subject
follows the C3 inquiry arc, generates a **single lesson** positioned within a unit arc, and
**points to** primary sources rather than reproducing them.

Lessons follow the C3 Framework inquiry arc:
- Developing compelling and supporting questions — sparks curiosity and drives a unit
- Applying disciplinary concepts and tools — from civics, economics, geography, and history
- Evaluating sources and using evidence — disciplinary literacy and critical thinking
- Communicating conclusions and taking informed action — civic application

**C3 Framework note.** The C3 Framework is an *inquiry design* framework, not a standards document. Use C3 for instructional design (the inquiry arc, sourcing, argumentation, civic action), but the lesson's content scope and the verbatim standard must come from the **state** standard — never substitute a C3 dimension or indicator for the standard, and never fall back to C3 when a state standard is unavailable.

## Gather inputs

If the user has not already provided the following, ask for them before generating:

- **Grade band**: K–2, 3–5, 6–8, or 9–12
- **Topic or era**: e.g., "Reconstruction," "the civil rights movement," "ancient Rome," "World War I"
- **Compelling question** (optional — you will draft one if not provided): a contestable, civically resonant question that could anchor a multi-day unit
- **Specific standard or focus skill** (optional): e.g., "causation," "sourcing," "continuity and change over time"
- **State** (required): Social studies standards are state-specific. If the teacher does not name a state and it is not inferrable, ask.

Do not ask about Taking Informed Action, multi-discipline integration, or curriculum context — those are out of scope for this skill.


## Standards grounding

Follow **Step 2 — Ground in standards** in SKILL.md: if the Learning Commons Knowledge Graph
is connected, use the Social Studies section of `references/learning-commons-kg.md`; if not,
proceed from best knowledge and add the disclaimer footer.

## Draft a compelling question (if not provided)

The compelling question must be:
- Genuinely contestable (not a yes/no or factual lookup)
- Civically or humanly resonant — students should feel it matters
- Answerable through historical evidence
- Appropriate in complexity for the grade band

Examples by grade band:
- K–2: "Why do people move to new places?" / "How do communities change over time?"
- 3–5: "Was Westward Expansion good for America?" / "What made the American Revolution possible?"
- 6–8: "Was World War I inevitable?" / "How did ordinary people shape the civil rights movement?"
- 9–12: "When is civil disobedience justified?" / "Did Reconstruction succeed or fail — and for whom?"


## Build the lesson plan

Build the lesson plan with the following sections — these become the `sections` array of the
`lesson.json` (the material source) in Step 5 — Output (one JSON section per `##` heading below; the template's
formatting hints map to renderer block types: blockquotes → `callout` blocks, bold labels →
`labeled` blocks, lists → `bullets`). Adjust vocabulary, task complexity, and source type by
grade band (see guidance below).

**For all lessons**
Include at least one visual scaffold that appears concretely on the student page — the
`source_card` excerpts themselves, a `fill_table` evidence organizer, or a timeline —
registered in `shared` and pulled via
`from_shared` so the same scaffold appears in the lesson plan with the teacher-facing
rationale beside it.

Be sure that overall timing and timing for each section is realistic - do not overload the lesson.

---

### Section structure — teaching order

1. **At a glance** — grade band; time; standard verbatim in a `special` callout (the ONE
   verbatim quote — everywhere else standards go by code + short gist); a one-line lesson arc
   naming the phases with their minutes (e.g. "Hook 5 -> source work 20 -> discussion 15 ->
   exit 10") so the shape of the lesson is visible before any detail; the lesson's C3 inquiry
   focus in plain words (e.g. "C3: evaluating sources and using evidence"); materials —
   name each item plainly.
2. **Compelling & supporting questions** — the unit-level question, and the narrower question
   this single lesson investigates (one of the 3–5 that would make up the full unit).
3. **Lesson goals & background for the teacher** — 1–2 SWBATs; assumed prior knowledge,
   specific; 2–3 anticipated challenges for this topic and source set (*what students do* /
   *why it happens* / *teacher move*); Key
   vocabulary (4–6 terms, defined at grade level, each introduced at the moment the
   lesson needs it). The background content itself lives inside the lesson sequence, in the
   phase that delivers it.
4. **Source set (2 sources)** — sources are real, high-quality, and specifically cited
   (title, author, date, archive). If you have web search, confirm before using. A
   public-domain text source (pre-1929, government documents) gets an excerpt reproduced, sized to the analysis the questions ask of it
   as a `source_card`; an image, photograph, political cartoon, or copyrighted text isn't
   reproduced — name it (title, citation, where to find it) in Materials and the phase that
   uses it. Register each reproduced source in `shared` under its own key. For each source:
   the card itself (its citation carries where the text lives — full URL when you verified it
   resolves this session; otherwise the archive and collection by name, nothing more — the
   same rule covers call numbers and catalog IDs, which appear only verified) plus
   ONE sentence of why this source, as a labeled line. Procurement details, search tips, and
   alternate locations don't help a teacher mid-prep — leave them out. Close the section with
   one sentence on the pairing — the tension or contrast the two sources create.
5. **Lesson sequence** — phases in teaching order, minutes summing exactly to the period:
   background knowledge (this phase carries its content inline — the short labeled chunks
   the teacher actually says, a half page at most, never an essay) → source work with
   **2–3 guided analysis questions** (scaffolded:
   observe → source or contextualize → corroborate and connect to the supporting question) →
   discussion → exit ticket.
6. **Exit ticket** — students answer the supporting question with evidence from the sources.
   Sized to the minutes remaining in the period: a claim plus one or two pieces of cited
   evidence, per the grade band below — never a take-home essay. 2–3 success-criteria bullets.
7. **If you adapt this lesson** — the 2–3 parts the lesson depends on, each named as the part itself
   (a noun phrase) with a one-sentence reason grounded in the standard, including the lesson's
   central organizer or source-work structure and its one-sentence why.

## Grade-Band Guidance

Apply these adjustments throughout the lesson:

**K–2**
- Background knowledge delivered as read-aloud or class discussion, not independent reading
- Sources: photographs, illustrations, artifacts, oral histories — avoid dense text
- Analysis questions are discussed orally before writing
- Exit ticket: drawing + 1–2 dictated or written sentences; or a class discussion with teacher-recorded responses
- Vocabulary: 4 words max, defined with visuals or gestures

**3–5**
- Background knowledge can be a short informational text (Lexile 600–850) or teacher-led mini-lecture
- Sources: accessible primary sources with some scaffolding (sentence-level glosses on hard vocabulary); photographs and short documents work well
- Analysis questions answered in writing
- Exit ticket: 1 paragraph using the claim-evidence-reasoning structure
- Vocabulary: 5–6 words; students interact with words before source reading

**6–8**
- Background knowledge as assigned reading or lecture notes; students should be able to read and annotate independently
- Sources: more complex primary sources (letters, speeches, political cartoons, data); students expected to do basic sourcing independently
- Analysis questions answered in writing
- Exit ticket: short constructed response (1–2 paragraphs), evidence-based; may include a claim + two pieces of evidence
- Vocabulary: disciplinary terms emphasized (e.g., "corroborate," "perspective," "contextualize")

**9–12**
- Background knowledge delivered via complex texts; students expected to take notes and synthesize
- Sources: challenging primary and secondary sources; students source, contextualize, and corroborate independently
- Analysis questions push toward argument construction and acknowledgment of counterevidence
- Exit ticket: a claim with cited evidence and reasoning, acknowledging complexity — sized to the minutes remaining
- Vocabulary: discipline-specific and college-level terms assumed or quickly reviewed

## Writing lesson.json — social studies mapping

*Every path writes this into `lesson.json` (5a); otherwise it decides content and which page carries
it, never layout.*

When you reach Step 5 (Output) in SKILL.md, register social-studies content in `shared` and
compose `documents[]` like this:

- `shared.subject`: `"Social Studies"`.
- `shared.standard_code` / `shared.standard_text`: the C3 or state standard, verbatim
- `shared.supporting_question`: the supporting question (one sentence, student-facing).
- Each source as its own key — `shared.source_a`, `shared.source_b`: a `source_card` block
  (title, author, date, origin, **excerpt** — reproduce a public-domain excerpt sized to the analysis when
  the source is pre-1929 or government text). A source you cannot reproduce (an image,
  political cartoon, photograph, copyrighted text) is named in the lesson plan — title,
  citation, where to find it — not represented on the student page.
  When you write an excerpt that paraphrases or composites period
  language rather than quoting a specific document verbatim, set `origin` to
  `"adapted from <publication>, <year>"` so the card is honest about provenance — and cite
  the collection, not a page number: page-precise citations ("p. 254") belong only on text
  quoted verbatim from that page, and every quotation is attributed to the document it
  actually comes from. Register
  each *Why this source* line under a teacher-only key (`shared.source_a_rationale`, etc.)
  so it never renders on the student page — one sentence; the citation already says where
  the text lives.
- Each guided analysis question as `shared.q1`..`q3` (2–3 questions): `{student: <question>}`. Every question names its target — "Source A", "Source B", or "both sources" — a student with two sources in hand can't act on "this source".
- `shared.exit_ticket`: `{student: <exit-ticket prompt>, teacher?: <collection note>}`.
  The three sort entries (standard labels, explicit criteria) are a `cards` block you place
  in the lesson plan after pulling the exit ticket (see `example_lesson.json`).
- `shared.vocabulary`, `shared.misconceptions`, `shared.look_fors` as in the
  `references/lesson-json.md` schema.

**Documents to emit.** Social-studies inquiry lessons always have written analysis
questions, so **always include `id: "student_materials"`** alongside `lesson_plan` and
`observation_template`. When sources are registered, also include `id: "source_packet"`
(one `from_shared` per source, plus a one-line "Read these with the worksheet" note). The
student worksheet opens with "*See your Source Packet for Source A and Source B.*"

**Student page layout** (the `id: "student_materials"` document):

```
sections:
  "Supporting question"    callout(student-task) from_shared:supporting_question
  "Sources"                from_shared:source_a ; from_shared:source_b
  "Analyze the sources"    for each question k:
                             group[ {type: from_shared, key: qk, label: "k"},
                                    answer_box ]
                           page_break
  "Make your claim"        group[ from_shared:exit_ticket, answer_box ~180pt ]
```

The Background-Knowledge Builder, source-pairing rationale, and *Why chosen / Where to find
it* live only in the `lesson_plan` document — pull them with their teacher-only keys there.

**Observation template layout**: as in `references/math.md`, with `fill_table` headers
`[Student, Evidence of thinking, Instructional move]`.

Alongside the documents, briefly note which source collection(s) likely have the recommended
sources, and any coherence flag about assumed prior knowledge.

---

Copyright 2026 Anthropic, PBC · Copyright 2026 Learning Commons · SPDX-License-Identifier: Apache-2.0
